In 45 minutes you'll stand up Claude Code in Amazon Bedrock, teach it your team's conventions with CLAUDE.md, and turn your everyday workflows into reusable agent skills. You'll leave with a working, team-tuned agentic dev environment on Bedrock.

Watch recording

Keynotes, demos, and conversations with the teams behind Claude. Recorded at Code w/ Claude 2026 San Francisco and ready to replay.