The mechanics that separate basic Claude Code use from real leverage: CLAUDE.md done well, wiring tools in with MCP, packaging team knowledge as skills, and using auto mode safely.

Watch recording

Keynotes, demos, and conversations with the teams behind Claude. Recorded at Code w/ Claude 2026 San Francisco and ready to replay.