Routines turn Claude Code into a proactive teammate that reads your repo and opens a PR before you've opened your laptop. You'll see one built end to end, learn the trigger, context, and steering decisions behind any routine, and leave one /schedule command away from your first.

Watch recording

Keynotes, demos, and conversations with the teams behind Claude. Recorded at Code w/ Claude 2026 San Francisco and ready to replay.