A hands-on build session for Claude Managed Agents. You'll deploy a production-ready agent from scratch, then debug and monitor it live in the developer console.

Watch recording

Keynotes, demos, and conversations with the teams behind Claude. Recorded at Code w/ Claude 2026 San Francisco and ready to replay.