In this hands-on workshop, you'll provision Claude in Microsoft Foundry, connect it to a real MCP server with Claude Code, and build a working agent. You'll leave with running code and a cupcake to prove it.

Watch recording

Keynotes, demos, and conversations with the teams behind Claude. Recorded at Code w/ Claude 2026 San Francisco and ready to replay.