Three of Europe's fastest-scaling tech companies made three different bets on Claude: Delivery Hero built an autonomous agent that now merges 100+ PRs a day, Doctolib governs Claude Code across its entire healthcare engineering org, and monday.com ships it inside the product to users who've never written code. Hear what they built, where it broke, and how they stay ahead of a model that changes every few months.

Watch recording

Keynotes, demos, and conversations with the teams behind Claude. Recorded at Code w/ Claude 2026 San Francisco and ready to replay.