There are trading signals in production at Man Group right now — running real capital — that were researched, backtested, and proposed by AI. Tushara Fernando shares what made that possible inside a regulated investment firm: a governed skills framework and core data layer that taught Claude Code how Man Group's quants have worked for decades, now scaled across ~750 developers and quants and 100+ skills. Walk away with the governance model that lets compliance say yes to AI on your most load-bearing workflows.

Watch recording

Keynotes, demos, and conversations with the teams behind Claude. Recorded at Code w/ Claude 2026 San Francisco and ready to replay.