A live build from zero to deployed in thirty minutes. We'll build a feedback app spanning five roles and the full software lifecycle, using Claude and Google Cloud alongside subagents, MCP servers, and custom skills. You can test the finished app at the end of the session.

Watch recording

Keynotes, demos, and conversations with the teams behind Claude. Recorded at Code w/ Claude 2026 San Francisco and ready to replay.