At Spotify, 96% of engineers now code with AI and PR frequency is up 60% — so the constraint has moved from writing code to orchestrating it. Niklas Gustavsson, Chief Architect & VP of Engineering, shares how Spotify built Honk, a background coding agent running on the Agent SDK, plugged it into their Fleetshift migration platform and Backstage software catalog, and learned that the same standardization that makes teams effective makes agents effective too. Walk away with Spotify's bets on developer experience for agents — and why firmer guardrails are accelerators, not constraints.

Watch recording

Keynotes, demos, and conversations with the teams behind Claude. Recorded at Code w/ Claude 2026 San Francisco and ready to replay.