Head-to-head agent build-off on a shared game harness. Build an agent, submit runs, watch scores and a live game feed stream to the leaderboard on the big screen. Can you build the top-performing agent in the room?

Keynotes, demos, and conversations with the teams behind Claude. Recorded at Code w/ Claude 2026 San Francisco and ready to replay.