Every time you close a session, your agent loses everything it learned. In this workshop, you'll wire persistent memory onto a Claude agent and then use Dreaming to batch-consolidate past transcripts into structured recall. By the end of the 45 minutes, you'll have an agent that remembers across sessions and you'll know how to set this up for your own agents.

Keynotes, demos, and conversations with the teams behind Claude. Recorded at Code w/ Claude 2026 San Francisco and ready to replay.