Omni built the best agentic harness for analytics tailored for and powered by Claude models, with 99% of the platform's code written using Claude Code. Cofounder & CTO Chris Merrick shows how they architect their multi-agent system, design and size their tools, and evaluate effectiveness.

Watch recording

Keynotes, demos, and conversations with the teams behind Claude. Recorded at Code w/ Claude 2026 San Francisco and ready to replay.