Built rubric-driven replayable eval system from real user projects giving quality/cost/latency/error/token signals in <6 hours per model change. Evolved into dev flywheel powered by real user dissatisfaction signals.

Keynotes, demos, and conversations with the teams behind Claude. Recorded at Code w/ Claude 2026 San Francisco and ready to replay.

Evals for taste: Hill-climbing a slide-generation agent | Session | Code w/ Claude 2026