Leveraging Claude Cowork to optimize high-stakes workflows and fight financial crime. In-house MCPs, MCP gateways, evals, deploying critical workflows in production for analyst teams.

Watch recording

Keynotes, demos, and conversations with the teams behind Claude. Recorded at Code w/ Claude 2026 San Francisco and ready to replay.

Fighting financial crime with Claude Cowork | Session | Code w/ Claude 2026