Zero to shipped: getting Claude to produce coherent multi-character narratives with interlocking clues. Generation pipeline for print-ready PDF kits. Cross-border VAT compliance automated with Claude Code agent.

Keynotes, demos, and conversations with the teams behind Claude. Recorded at Code w/ Claude 2026 San Francisco and ready to replay.