Extending Claude Code capabilities for creating marketing assets and documentation. Council of Claude Code instances working together.

Keynotes, demos, and conversations with the teams behind Claude. Recorded at Code w/ Claude 2026 San Francisco and ready to replay.