Claude solved execution but shipping agents into a specialized professional workflow like content marketing surfaces two harder problems: making agents fit the workflow marketers already run, and engineering a harness that clears the enterprise quality bar. Claude Managed Agents and the Claude Agent SDK let us iterate fast enough to hit that bar, and this talk shares the opinionated lessons from building AirOps Next (Quill, Playbooks, Inbox) on top of them.

Watch recording

Keynotes, demos, and conversations with the teams behind Claude. Recorded at Code w/ Claude 2026 San Francisco and ready to replay.

How AirOps chases friction to build AI products with Claude | Session | Code w/ Claude 2026