Transport engineer in Kampala. Road appraisal takes weeks/$10Ks. Built TARA: dashcam footage to complete economic appraisal in 5min/$6. Solo in 6 days for hackathon, won Keep Thinking Prize from ~500 submissions. Three-channel workflow.

Keynotes, demos, and conversations with the teams behind Claude. Recorded at Code w/ Claude 2026 San Francisco and ready to replay.