See how Anthropic engineers actually use Claude Code day to day. You'll configure a real repo the way we do internally: project context files, custom commands, hooks, and subagents. Then run the same task stock versus tuned and see the difference for yourself.

Keynotes, demos, and conversations with the teams behind Claude. Recorded at Code w/ Claude 2026 San Francisco and ready to replay.