Zero employees from Estonia. Shipping macOS gesture-to-MIDI app, Eurorack modules, remote synthesiser platform, collaborative music machine. Claude across C++, Swift, Elixir, PCB design, go-to-market. Hackathon Creative Exploration prize.

Keynotes, demos, and conversations with the teams behind Claude. Recorded at Code w/ Claude 2026 San Francisco and ready to replay.