System design of agentic research assistant built unconventionally: one component outputs plan in custom Turing-incomplete programming language, another interprets it, quiver of models executes concrete tasks. Architectural choices as concrete instantiations of company values.

Watch recording

Keynotes, demos, and conversations with the teams behind Claude. Recorded at Code w/ Claude 2026 San Francisco and ready to replay.