Build and ship a working incident-investigator agent on Anthropic's Managed Agents platform: define an Agent, Environment, and Session, stream events, and wire up custom tools, all in six functions. You'll leave with a running agent, the mental model for the server-side loop, and a roadmap to production features like subagents, vaults, and memory.

Keynotes, demos, and conversations with the teams behind Claude. Recorded at Code w/ Claude 2026 San Francisco and ready to replay.