Agent that improves itself daily by treating instructions as code: edited, reviewed, merged like any PR. Writing skills that teach agents how to think (not what to do). Closing feedback loop so team judgment flows back automatically.

Watch recording

Keynotes, demos, and conversations with the teams behind Claude. Recorded at Code w/ Claude 2026 San Francisco and ready to replay.