Tried to translate elaborate Claude Code workgraph into notepad anyone could use. Learned boundaries of over-engineering. Growing belief that less is more.

Keynotes, demos, and conversations with the teams behind Claude. Recorded at Code w/ Claude 2026 San Francisco and ready to replay.