When does logic belong in a tool, a skill, or a subagent? You'll learn the decision framework by doing: inherit a 402-line inventory agent, decompose it live on Claude Managed Agents, and run evals after every change to see what flips.

Keynotes, demos, and conversations with the teams behind Claude. Recorded at Code w/ Claude 2026 San Francisco and ready to replay.

Tool, skill, or subagent? Decomposing an agent that outgrew its prompt | Session | Code w/ Claude 2026