Three real builds: SaaS product in 10 days, multi-city community on MCP integrations, enterprise advisory pipeline. Code was easy part. Hard part: product judgment, context engineering, knowing what to build.

Keynotes, demos, and conversations with the teams behind Claude. Recorded at Code w/ Claude 2026 San Francisco and ready to replay.