AI saves lawyers countless hours on research; AI helps developers reason through complex technical systems. Patent law is unique in demanding both simultaneously—researching across millions of documents while comprehending the technical intricacies of novel inventions. The result: a profession undergoing more radical change than any other, and a wealth engineering problems at the frontier of what’s possible with LLMs.

Watch recording

Keynotes, demos, and conversations with the teams behind Claude. Recorded at Code w/ Claude 2026 San Francisco and ready to replay.

Where code meets court: AI at the legal-technical frontier | Session | Code w/ Claude 2026