Base44 went from one engineer to hyper-growth — getting acquired by Wix, absorbing a wave of new engineers, then shipping faster than any reasonable hiring plan could carry. Claude Code is what kept the team moving through three different bottlenecks: ramping new engineers, compressing the experiment-and-validate cycle, and keeping the lights on as the surface area grew. This talk goes deep on the patterns at each phase — and on the "elegant simplicity" principle that kept the architecture intentionally boring so Claude Code could keep up at every step.

Watch recording

Keynotes, demos, and conversations with the teams behind Claude. Recorded at Code w/ Claude 2026 San Francisco and ready to replay.

From one person to 80: Scaling a hypergrowth engineering org with Claude Code | Session | Code w/ Claude 2026