Cut cost, manage context, boost intelligence. In this session, we'll show you how to put our latest platform capabilities to work. Through live demos you'll see what great prompt caching looks like, learn to keep context lean for long-running agents with tool search, programmatic tool calling, and compaction, and use the advisor strategy for a cost-effective intelligence boost.

Watch recording

Keynotes, demos, and conversations with the teams behind Claude. Recorded at Code w/ Claude 2026 San Francisco and ready to replay.