Vibecoding a beautiful, working prototype is easier than ever. Running a platform that non-developers use to ship production software is a different engineering problem. Today, software built on Lovable serves 600M+ monthly sessions. In this session, Fabian Hedin, Cofounder and CTO of Lovable, walks through the systems Lovable built to run Claude reliably at consumer scale — the fleet-learning layer that catches coding mistakes, the eval loop that gates every model release, and how to keep Lovable itself improving.

Watch recording

Keynotes, demos, and conversations with the teams behind Claude. Recorded at Code w/ Claude 2026 San Francisco and ready to replay.