Building agents used to mean spending development cycles on secure infrastructure, state management, permissioning, and reworking your agent loops for every model upgrade. Managed Agents, on the Claude Platform, now handles that layer for you. This session covers the fundamentals of building and deploying a production-grade agent at scale and you'll also get to hear from industry leaders on the future of agentic infrastructure

Watch recording

Keynotes, demos, and conversations with the teams behind Claude. Recorded at Code w/ Claude 2026 San Francisco and ready to replay.

How to get to production faster with Claude Managed Agents | Session | Code w/ Claude 2026