How memory and dreaming turn Claude Managed Agents into self-learning systems. This session walks through design considerations for memory architectures and how dreaming verifies and enriches memory between sessions.

Watch recording

Keynotes, demos, and conversations with the teams behind Claude. Recorded at Code w/ Claude 2026 San Francisco and ready to replay.