Hands-on techniques for testing and comparing models against your use case, so you can make a confident call each time a new release ships.

Watch recording

Keynotes, demos, and conversations with the teams behind Claude. Recorded at Code w/ Claude 2026 San Francisco and ready to replay.