When agentic coding goes from individual tool to org-wide default, the tool isn't the hard part…your processes are. Fiona Fung, Leader for Engineering and Product for Claude Code and Cowork, walks through how the bottlenecks changed at Anthropic (review, ownership, hiring) and the norms we rewrote to keep shipping.

Watch recording

Keynotes, demos, and conversations with the teams behind Claude. Recorded at Code w/ Claude 2026 San Francisco and ready to replay.