Routines turn Claude Code into a proactive teammate that reads your repo and opens a PR before you've opened your laptop. You'll see one built end to end, learn the trigger, context, and steering decisions behind any routine, and leave one /schedule command away from your first.

Watch recording

Keynotes, demos, and conversations with the teams behind Claude. Recorded at Code w/ Claude 2026 San Francisco and ready to replay.

Stop babysitting your agents | Session | Code w/ Claude 2026