Adaptive thinking and effort controls give developers a new decision: how much should Claude reason for a given task? This session covers thinking budgets, effort levels, and the cost, latency, and quality tradeoffs involved.

Watch recording

Keynotes, demos, and conversations with the teams behind Claude. Recorded at Code w/ Claude 2026 San Francisco and ready to replay.

The thinking lever | Session | Code w/ Claude 2026