Three patterns shaped Legora's legal-AI agent: what they could reuse from coding agents, what they had to translate, and what they had to invent. Hear Staff Software Engineer Jakob Emmerling share how Legora rebuilt document editing, linting, and bulk review around coding-agent principles and see the agent live.

Watch recording

Keynotes, demos, and conversations with the teams behind Claude. Recorded at Code w/ Claude 2026 San Francisco and ready to replay.