A twenty-minute summary of what's new in Claude Code: what shipped, why we built it, and how to get started.

Watch recording

Keynotes, demos, and conversations with the teams behind Claude. Recorded at Code w/ Claude 2026 San Francisco and ready to replay.

What's new in Claude Code | Session | Code w/ Claude 2026