When Opus 4.5 landed, v0 was ready on day one — not by luck, but by design. Guillermo Rauch sits down with Angela Jiang at Anthropic to unpack how Vercel architects for model step-changes: the bets that paid off, the ones that didn't, and what becoming an "agent-pilled company" actually looks like inside a frontier platform team.

Watch recording

Keynotes, demos, and conversations with the teams behind Claude. Recorded at Code w/ Claude 2026 San Francisco and ready to replay.