The mechanics that separate basic Claude Code use from real leverage: CLAUDE.md done well, wiring tools in with MCP, packaging team knowledge as skills, and using auto mode safely.

Keynotes, demos, and conversations with the teams behind Claude. Recorded at Code w/ Claude 2026 San Francisco and ready to replay.