Routines turn Claude Code into a proactive teammate that reads your repo and opens a PR before you've opened your laptop. You'll see one built end to end, learn the trigger, context, and steering decisions behind any routine, and leave one /schedule command away from your first.

Keynotes, demos, and conversations with the teams behind Claude. Recorded at Code w/ Claude 2026 San Francisco and ready to replay.