A hands-on build session for Claude Managed Agents. You'll deploy a production-ready agent from scratch, then debug and monitor it live in the developer console.

Keynotes, demos, and conversations with the teams behind Claude. Recorded at Code w/ Claude 2026 San Francisco and ready to replay.