In this hands-on workshop, you'll provision Claude in Microsoft Foundry, connect it to a real MCP server with Claude Code, and build a working agent. You'll leave with running code and a cupcake to prove it.

Keynotes, demos, and conversations with the teams behind Claude. Recorded at Code w/ Claude 2026 San Francisco and ready to replay.