Three teams building AI-native products — Cognition, Gamma, and Harvey — discuss the architectural decisions behind their stacks. The conversation covers multi-agent orchestration, MCP in production, autonomous agent design, and the tradeoffs each team has worked through along the way.

Watch recording

Keynotes, demos, and conversations with the teams behind Claude. Recorded at Code w/ Claude 2026 San Francisco and ready to replay.