Building with Claude on Google Cloud
A live build from zero to deployed in thirty minutes. We'll build a feedback app spanning five roles and the full software lifecycle, using Claude and Google Cloud alongside subagents, MCP servers, and custom skills. You can test the finished app at the end of the session.
Details
City
San Francisco, USA
Date
May 6, 2026
Time
04:05PM – 04:35PM
Speaker(s)
Ivan Nardini
Google Cloud
Watch recording

Anthropic's developer conference, recorded
Keynotes, demos, and conversations with the teams behind Claude. Recorded at Code w/ Claude 2026 San Francisco and ready to replay.