GitHub’s Copilot team ships Claude to millions of developers across chat, CLI, coding agent, and code review, and has become one of the most demanding users of the Claude Platform. GitHub CPO Mario Rodriguez and Anthropic’s Brad Abrams break down how the team pushes quality up and costs down at scale, from caching and evaluation to the new Advisor strategy. Walk away with patterns you can apply to your own Claude-powered product.

Watch recording

Keynotes, demos, and conversations with the teams behind Claude. Recorded at Code w/ Claude 2026 San Francisco and ready to replay.