Most teams shipping AI products can't build evals that predict how a model will actually perform in production. Michele Catasta, President & Head of AI at Replit, shares how his team closed that gap with ViBench — a public vibe-coding benchmark that scores whether the generated app works — and the offline/online evaluation loop behind Replit Agent that turns weeks of engineering into compounding overnight gains. Anthropic's Hannah Moran joins to share what separates evals that look rigorous from ones that actually help teams adopt new models with confidence.

Watch recording

Keynotes, demos, and conversations with the teams behind Claude. Recorded at Code w/ Claude 2026 San Francisco and ready to replay.