How a marketing hire at a wholesale cigar company used Claude Code to out-ship his dev agency and become the most effective engineer his company never hired, and the four-part framework anyone can borrow.

Keynotes, demos, and conversations with the teams behind Claude. Recorded at Code w/ Claude 2026 San Francisco and ready to replay.