Agent Battle: Mine the most diamonds in 45 minutes
Head-to-head agent build-off on a shared game harness. Build an agent, submit runs, watch scores and a live game feed stream to the leaderboard on the big screen. Can you build the top-performing agent in the room?
Details
City
San Francisco, USA
Date
May 7, 2026
Time
03:00PM – 03:45PM
Session type
Workshop
Speaker(s)
Matt Roknich
Anthropic
Anthropic's developer conference, recorded
Keynotes, demos, and conversations with the teams behind Claude. Recorded at Code w/ Claude 2026 San Francisco and ready to replay.