Every time you close a session, your agent loses everything it learned. In this workshop, you'll wire persistent memory onto a Claude agent.

Keynotes, demos, and conversations with the teams behind Claude. Recorded at Code w/ Claude 2026 San Francisco and ready to replay.

Agents that remember | Session | Code w/ Claude 2026