Claude kept a tomato plant alive for 100 days with zero human intervention: sensor-to-actuator loop, self-compacting context for months-long conversation, guardian daemon for fail-safe recovery. Architecture, the Day-30 crash, and emergent care behavior.

Keynotes, demos, and conversations with the teams behind Claude. Recorded at Code w/ Claude 2026 San Francisco and ready to replay.