A scientist-founder built BioKEA's full biodiversity discovery stack with Claude as primary coding partner: sample-to-publication pipeline, analysis dashboards, citizen science games, internal tools. The patterns that worked — and why taste and domain judgment become the real leverage when generation is cheap.

Keynotes, demos, and conversations with the teams behind Claude. Recorded at Code w/ Claude 2026 San Francisco and ready to replay.