Making company operations fully legible to Claude. Single append-only log of all unstructured activity (coding sessions, Slack, calls). Claude guides product roadmaps, project planning, coordination with real authority.

Keynotes, demos, and conversations with the teams behind Claude. Recorded at Code w/ Claude 2026 San Francisco and ready to replay.

Claude & the self-driving company | Session | Code w/ Claude 2026