The founder behind Claude Code hackathon-winning Elisa project on keeping Claude Code architecturally coherent at ~10k lines/day: CLAUDE.md at every directory level as a system prompt for the codebase, a staleness table so docs never rot, and a full backend rewrite in one evening because the boundaries were right.

Keynotes, demos, and conversations with the teams behind Claude. Recorded at Code w/ Claude 2026 San Francisco and ready to replay.