When does logic belong in a tool, a skill, or a subagent? You'll learn the decision framework by doing: inherit a 402-line inventory agent, decompose it live on Claude Managed Agents, and run evals after every change to see what flips.

Keynotes, demos, and conversations with the teams behind Claude. Recorded at Code w/ Claude 2026 San Francisco and ready to replay.