Hex's dreaming infrastructure transforms end-user agent interactions into trusted, governed data context validated by data team. Extremely practical for building dreaming systems, including missteps.

Keynotes, demos, and conversations with the teams behind Claude. Recorded at Code w/ Claude 2026 San Francisco and ready to replay.