One person (plus Claude) resurrected a 1999 Visual Basic 6 MMORPG by letting Claude explore the original game first, build its own tools, then port to a modern stack with remarkably little friction. How front-loading context-building makes Claude dramatically more effective downstream.

Keynotes, demos, and conversations with the teams behind Claude. Recorded at Code w/ Claude 2026 San Francisco and ready to replay.

Era Online: Resurrecting a 1999 MMORPG with Claude Code | Session | Code w/ Claude 2026