How we Claude Code
See how Anthropic engineers actually use Claude Code day to day. You'll configure a real repo the way we do internally: project context files, custom commands, hooks, and subagents. Then run the same task stock versus tuned and see the difference for yourself.
Details
City
San Francisco, USA
Date
May 7, 2026
Time
10:00AM – 10:45AM
Session type
Workshop
Speaker(s)
Thariq Shihipar
Anthropic
Anthropic's developer conference, recorded
Keynotes, demos, and conversations with the teams behind Claude. Recorded at Code w/ Claude 2026 San Francisco and ready to replay.