A personal injury lawyer with zero coding background won the Claude Code Global hackathon, then took CrossBeam — an AI permit review system — to production city pilots. Every feature traces to a recorded conversation with a domain expert. The "listen first" method for knowing what to build.

Keynotes, demos, and conversations with the teams behind Claude. Recorded at Code w/ Claude 2026 San Francisco and ready to replay.