Agent orchestration and team-wide collaborative planning that feeds into Claude Code. Improves input fed to Claude Code as code quality guardrail upfront; core code reviews as guardrail downstream.

Keynotes, demos, and conversations with the teams behind Claude. Recorded at Code w/ Claude 2026 San Francisco and ready to replay.

Measure twice, cut once: Closing the gap between AI intent and execution | Session | Code w/ Claude 2026