A cardiologist built pre-visit and post-visit clinical workflow tools using Claude as both coding partner and embedded AI. Full loop from clinical frustration to shipped software — plus EHR integration, HIPAA, and why engineers matter more, not less.

Keynotes, demos, and conversations with the teams behind Claude. Recorded at Code w/ Claude 2026 San Francisco and ready to replay.