Ship your first Managed Agent
Build and ship a working incident-investigator agent on Anthropic's Managed Agents platform: define an Agent, Environment, and Session, stream events, and wire up custom tools, all in six functions. You'll leave with a running agent, the mental model for the server-side loop, and a roadmap to production features like subagents, vaults, and memory.
Details
City
San Francisco, USA
Date
May 7, 2026
Time
11:00AM – 11:45AM
Session type
Workshop
Speaker(s)
Gagan Bhat
Anthropic
Anthropic's developer conference, recorded
Keynotes, demos, and conversations with the teams behind Claude. Recorded at Code w/ Claude 2026 San Francisco and ready to replay.