In 45 minutes you'll stand up Claude Code in Amazon Bedrock, teach it your team's conventions with CLAUDE.md, and turn your everyday workflows into reusable agent skills. You'll leave with a working, team-tuned agentic dev environment on Bedrock.

Keynotes, demos, and conversations with the teams behind Claude. Recorded at Code w/ Claude 2026 San Francisco and ready to replay.