Cut cost, manage context, boost intelligence. In this session, we'll show you how to put our latest platform capabilities to work. Through live demos you'll see what great prompt caching looks like, learn to keep context lean for long-running agents with tool search, programmatic tool calling, and compaction, and use the advisor strategy for a cost-effective intelligence boost. Together, they're a set of patterns you can apply to your agents today to get more from every token.

Watch recording

Keynotes, demos, and conversations with the teams behind Claude. Recorded at Code w/ Claude 2026 San Francisco and ready to replay.