Local agents hit a ceiling — they compete for your machine's resources, can't verify their own work, and bottleneck at one or two tasks at a time. Alexi Robbins, Head of Engineering for Cursor's async agents, share how they gave each agent its own isolated VM so agents can write code, spin up browsers, test their own changes, and deliver merge-ready PRs in parallel — now behind 30%+ of Cursor's internal merged PRs.

Watch recording

Keynotes, demos, and conversations with the teams behind Claude. Recorded at Code w/ Claude 2026 San Francisco and ready to replay.