At Datadog, 90% of engineers adopted AI coding tools for production work in the last four months, with Claude Code driving two-thirds of that usage. As sessions grew more ambitious, the reusable tools they produced — for verification, debugging, orchestration — sprawled into unmaintainable one-offs. Sesh Nalla, VP of Engineering, shares how Datadog built Temper: a constrained framework that produces secure, reusable tools that compound across sessions and teams instead.

Watch recording

Keynotes, demos, and conversations with the teams behind Claude. Recorded at Code w/ Claude 2026 San Francisco and ready to replay.