Building agents used to mean spending development cycles on secure infrastructure, state management, permissioning, and reworking your agent loops for every model upgrade. Managed Agents, on the Claude Platform, now handles that layer for you. This session covers how to build and deploy a production-grade agent at scale.

Watch recording

Keynotes, demos, and conversations with the teams behind Claude. Recorded at Code w/ Claude 2026 San Francisco and ready to replay.

How to get to production faster with Claude Managed Agents | Session | Code w/ Claude 2026