Ever wonder how the Claude Code team uses Claude Code themselves? Watch Boris Cherney, Head of Claude Code, and Jarred Sumner, creator of Bun, livestream their everyday workflows together.

Watch recording

Keynotes, demos, and conversations with the teams behind Claude. Recorded at Code w/ Claude 2026 San Francisco and ready to replay.

Live coding session with Boris Cherny and Jarred Sumner | Session | Code w/ Claude 2026