How memory and dreaming turn Claude Managed Agents into self-learning systems. This session walks through design considerations for memory architectures and how dreaming verifies and enriches memory between sessions.

Watch recording

Keynotes, demos, and conversations with the teams behind Claude. Recorded at Code w/ Claude 2026 San Francisco and ready to replay.

Memory and dreaming for self-learning agents | Session | Code w/ Claude 2026