Hands-on techniques for testing and comparing models against your use case, so you can make a confident call each time a new release ships.

Keynotes, demos, and conversations with the teams behind Claude. Recorded at Code w/ Claude 2026 San Francisco and ready to replay.