When agentic coding goes from individual tool to org-wide default, the tool isn't the hard part...your processes are. Fiona Fung, Director of Engineering for Claude Code, walks through what broke at Anthropic (review, ownership, hiring) and the norms we had to rewrite to keep shipping.

Watch recording

Keynotes, demos, and conversations with the teams behind Claude. Recorded at Code w/ Claude 2026 San Francisco and ready to replay.