Netflix scales Claude Code across 3,000+ developers using a maturity model that separates "uses AI" from "productively changes how software gets built." Eric Wendelin will walk you through the proficiencies and skills, the infrastructure for measuring them, and what we learned along the way.

Keynotes, demos, and conversations with the teams behind Claude. Recorded at Code w/ Claude 2026 San Francisco and ready to replay.