The capability curve
Frontier models are getting more capable, fast. Where the curve is going, and what it means for developers building on Claude.
Details
City
San Francisco, USA
Date
May 6, 2026
Time
05:35PM – 06:05PM
Speaker(s)
Alex Albert
Anthropic
Watch recording

Anthropic's developer conference, recorded
Keynotes, demos, and conversations with the teams behind Claude. Recorded at Code w/ Claude 2026 San Francisco and ready to replay.