Adaptive thinking and effort controls give developers a new decision: how much should Claude reason for a given task? This session covers thinking budgets, effort levels, and the cost, latency, and quality tradeoffs involved.

Watch recording

Keynotes, demos, and conversations with the teams behind Claude. Recorded at Code w/ Claude 2026 San Francisco and ready to replay.