What's new in Claude Code
A twenty-minute summary of what's new in Claude Code: what shipped, why we built it, and how to get started.
Details
City
San Francisco, USA
Date
May 6, 2026
Time
10:30AM – 11:00AM
Speaker(s)
Dickson Tsai
Anthropic
Watch recording

Anthropic's developer conference, recorded
Keynotes, demos, and conversations with the teams behind Claude. Recorded at Code w/ Claude 2026 San Francisco and ready to replay.