The mechanics that separate basic Claude Code use from real leverage: CLAUDE.md done well, wiring tools in with MCP, packaging team knowledge as skills, and using auto mode safely.

Demos and office hours run all day. Drop by for a demo between sessions. Sign up in advance for office hours. All times in Japan Standard Time (JST).

A note on language. Sessions run primarily in English with some in Japanese (marked on the agenda), and live simultaneous interpretation is available in both directions throughout the event. Office hours are held in English.

08:00 – 09:00
Check-in and breakfast
09:00 – 10:00
Opening keynote
·
(Main stage)
·
Angela Jiang
Anthropic
Cat Wu
Anthropic
Dianne Penn
Anthropic
Katelyn Lesse
Anthropic
10:00 – 10:30
Morning break
10:30 – 11:00
What's new in Claude Code
·
(
Main stage
)
·
Charmaine Lee
Anthropic
Memory and dreaming for self-learning agents
·
(
Breakout stage
)
·
Mahesh Murag
Anthropic
10:30 – 11:15
Picking the right model
·
(
Workshop
)
·
Rodrigo Olivares
Anthropic
11:15 – 11:45
The expanding toolkit
·
(
Breakout stage
)
·
Jake Dejno
Anthropic
11:30 – 12:15
Beyond the basics with Claude Code
·
(
Workshop
)
·
Sosuke Suzuki
Anthropic
12:00 – 12:30
How to get to production faster with Claude Managed Agents
·
(
Main stage
)
·
Jess Yan
Anthropic
Michael Cohen
Anthropic
Yusuke Kaji
Rakuten Group, Inc.
From "AI-assisted" to "AI-delegated": Redesigning the development process to standardize AI across the org
·
(
Breakout stage
 // presented in Japanese
)
·
Kohei Noguchi
CyberAgent, Inc. / MG-DX Inc.
12:30 – 14:00
Lunch
12:30 – 13:15
Stop babysitting your agents
·
(
Workshop
)
·
Sid Bidasaria
Anthropic
13:30 – 14:15
AI with Claude on AWS: From code to orchestration
·
(
Workshop
 // presented in Japanese
)
·
Kazuya Iwami
AWS
13:50 – 14:20
Rakuten's AI-nization: Autonomy × empowerment
·
(
Main stage
 // presented in Japanese
)
·
Yusuke Kaji
Rakuten Group, Inc.
The thinking lever
·
(
Breakout stage
)
·
Donny Greenberg
Anthropic
14:30 – 15:15
14:35 – 15:05
Building an AI-native engineering organization at Mizuho
·
(
Main stage
 // presented in Japanese
)
·
Kentaro Someya
Mizuho Financial Group, Inc.
Tatsuto Fujii
Mizuho Financial Group, Inc.
Running an AI-native engineering org
·
(
Breakout stage
)
·
Fiona Fung
Anthropic
15:20 – 15:50
The capability curve
·
(
Main stage
)
·
Theo Chu
Anthropic
Rebuilding SaaS for AI: Where the done-for-you experience finally began
·
(
Breakout stage
 // presented in Japanese
)
·
Ryu Yokoji
freee K.K.
15:30 – 16:15
Build AI agents using Claude in Microsoft Foundry
·
(
Workshop
 // presented in Japanese
)
·
Madoka Chiyoda
Microsoft
Nobu Tanahashi
Microsoft
16:05 – 16:35
How NRI picks models with business-task benchmarks: A continuous eval loop for enterprise adoption
·
(
Main stage
 // presented in Japanese
)
·
Yuki Kitamura
Nomura Research Institute, Ltd.
Building with Claude on Google Cloud
·
(
Breakout stage
 // presented in Japanese
)
·
Ivan Nardini
Google Cloud
Kaz Sato
Google Cloud
16:30 – 17:15
Build a proactive agent workflow with Claude Code
·
(
Workshop
)
·
Ash Prabaker
Anthropic
Christian Ryan
Anthropic
16:50 – 17:20
Getting more out of the Claude Platform
·
(
Main stage
)
·
Brad Abrams
Anthropic
Rod Howarth
Anthropic
Toward human-on-the-loop: How Mercari is transforming our software development into AI-native
·
(
Breakout stage
 // presented in Japanese
)
·
Yu Nakai
Mercari, Inc.
17:30 – 18:15
The prompting playbook
·
(
Workshop
)
·
Hannah Moran
Anthropic
17:35 – 18:05
The democratization of software development, and the future of the Japanese community
·
(
Main stage
 // presented in Japanese
)
·
Junichiro Tsuji
Anthropic
18:00 – 20:00
Evening reception

Keynotes, demos, and conversations with the teams behind Claude. Recorded at Code w/ Claude 2026 Tokyo and ready to replay.