In this hands-on workshop, you'll provision Claude in Microsoft Foundry, connect it to a real MCP server with Claude Code, and build a working agent. You'll leave with running code and a cupcake to prove it.

Demos and office hours run all day. Drop by for a demo between sessions. Sign up in advance for office hours. All times in Japan Standard Time (JST).

A note on language. Sessions run primarily in English with some in Japanese (marked on the agenda), and live simultaneous interpretation is available in both directions throughout the event. Office hours are held in English.

08:00 – 09:00
Check-in and breakfast
09:00 – 10:00
Opening keynote
·
(Main stage)
·
Angela Jiang
Anthropic
Cat Wu
Anthropic
Dianne Penn
Anthropic
Katelyn Lesse
Anthropic
10:00 – 10:30
Morning break
10:30 – 11:00
What's new in Claude Code
·
(
Main stage
)
·
Charmaine Lee
Anthropic
Memory and dreaming for self-learning agents
·
(
Breakout stage
)
·
Mahesh Murag
Anthropic
10:30 – 11:15
Picking the right model
·
(
Workshop
)
·
Rodrigo Olivares
Anthropic
11:15 – 11:45
The expanding toolkit
·
(
Breakout stage
)
·
Jake Dejno
Anthropic
11:30 – 12:15
Beyond the basics with Claude Code
·
(
Workshop
)
·
Sosuke Suzuki
Anthropic
12:00 – 12:30
How to get to production faster with Claude Managed Agents
·
(
Main stage
)
·
Jess Yan
Anthropic
Michael Cohen
Anthropic
Yusuke Kaji
Rakuten Group, Inc.
From "AI-assisted" to "AI-delegated": Redesigning the development process to standardize AI across the org
·
(
Breakout stage
 // presented in Japanese
)
·
Kohei Noguchi
CyberAgent, Inc. / MG-DX Inc.
12:30 – 14:00
Lunch
12:30 – 13:15
Stop babysitting your agents
·
(
Workshop
)
·
Sid Bidasaria
Anthropic
13:30 – 14:15
AI with Claude on AWS: From code to orchestration
·
(
Workshop
 // presented in Japanese
)
·
Kazuya Iwami
AWS
13:50 – 14:20
Rakuten's AI-nization: Autonomy × empowerment
·
(
Main stage
 // presented in Japanese
)
·
Yusuke Kaji
Rakuten Group, Inc.
The thinking lever
·
(
Breakout stage
)
·
Donny Greenberg
Anthropic
14:30 – 15:15
14:35 – 15:05
Building an AI-native engineering organization at Mizuho
·
(
Main stage
 // presented in Japanese
)
·
Kentaro Someya
Mizuho Financial Group, Inc.
Tatsuto Fujii
Mizuho Financial Group, Inc.
Running an AI-native engineering org
·
(
Breakout stage
)
·
Fiona Fung
Anthropic
15:20 – 15:50
The capability curve
·
(
Main stage
)
·
Theo Chu
Anthropic
Rebuilding SaaS for AI: Where the done-for-you experience finally began
·
(
Breakout stage
 // presented in Japanese
)
·
Ryu Yokoji
freee K.K.
15:30 – 16:15
Build AI agents using Claude in Microsoft Foundry
·
(
Workshop
 // presented in Japanese
)
·
Madoka Chiyoda
Microsoft
Nobu Tanahashi
Microsoft
16:05 – 16:35
How NRI picks models with business-task benchmarks: A continuous eval loop for enterprise adoption
·
(
Main stage
 // presented in Japanese
)
·
Yuki Kitamura
Nomura Research Institute, Ltd.
Building with Claude on Google Cloud
·
(
Breakout stage
 // presented in Japanese
)
·
Ivan Nardini
Google Cloud
Kaz Sato
Google Cloud
16:30 – 17:15
Build a proactive agent workflow with Claude Code
·
(
Workshop
)
·
Ash Prabaker
Anthropic
Christian Ryan
Anthropic
16:50 – 17:20
Getting more out of the Claude Platform
·
(
Main stage
)
·
Brad Abrams
Anthropic
Rod Howarth
Anthropic
Toward human-on-the-loop: How Mercari is transforming our software development into AI-native
·
(
Breakout stage
 // presented in Japanese
)
·
Yu Nakai
Mercari, Inc.
17:30 – 18:15
The prompting playbook
·
(
Workshop
)
·
Hannah Moran
Anthropic
17:35 – 18:05
The democratization of software development, and the future of the Japanese community
·
(
Main stage
 // presented in Japanese
)
·
Junichiro Tsuji
Anthropic
18:00 – 20:00
Evening reception

Keynotes, demos, and conversations with the teams behind Claude. Recorded at Code w/ Claude 2026 Tokyo and ready to replay.