A hands-on build session for Claude Managed Agents. You'll deploy a production-ready agent from scratch, then debug and monitor it live in the developer console.

Demos and office hours run all day. Drop by for a demo between sessions. Sign up in advance for office hours. All times in Japan Standard Time (JST).

A note on language. Sessions run primarily in English with some in Japanese (marked on the agenda), and live simultaneous interpretation is available in both directions throughout the event. Office hours are held in English.

08:00 – 09:00
Check-in and breakfast
09:00 – 10:00
Opening keynote
·
(Main stage)
·
Angela Jiang
Anthropic
Cat Wu
Anthropic
Dianne Penn
Anthropic
Katelyn Lesse
Anthropic
10:00 – 10:30
Morning break
10:30 – 11:00
What's new in Claude Code
·
(
Main stage
)
·
Charmaine Lee
Anthropic
Memory and dreaming for self-learning agents
·
(
Breakout stage
)
·
Mahesh Murag
Anthropic
10:30 – 11:15
Picking the right model
·
(
Workshop
)
·
Rodrigo Olivares
Anthropic
11:15 – 11:45
The expanding toolkit
·
(
Breakout stage
)
·
Jake Dejno
Anthropic
11:30 – 12:15
Beyond the basics with Claude Code
·
(
Workshop
)
·
Sosuke Suzuki
Anthropic
12:00 – 12:30
How to get to production faster with Claude Managed Agents
·
(
Main stage
)
·
Jess Yan
Anthropic
Michael Cohen
Anthropic
Yusuke Kaji
Rakuten Group, Inc.
From "AI-assisted" to "AI-delegated": Redesigning the development process to standardize AI across the org
·
(
Breakout stage
 // presented in Japanese
)
·
Kohei Noguchi
CyberAgent, Inc. / MG-DX Inc.
12:30 – 14:00
Lunch
12:30 – 13:15
Stop babysitting your agents
·
(
Workshop
)
·
Sid Bidasaria
Anthropic
13:30 – 14:15
AI with Claude on AWS: From code to orchestration
·
(
Workshop
 // presented in Japanese
)
·
Kazuya Iwami
AWS
13:50 – 14:20
Rakuten's AI-nization: Autonomy × empowerment
·
(
Main stage
 // presented in Japanese
)
·
Yusuke Kaji
Rakuten Group, Inc.
The thinking lever
·
(
Breakout stage
)
·
Donny Greenberg
Anthropic
14:30 – 15:15
14:35 – 15:05
Building an AI-native engineering organization at Mizuho
·
(
Main stage
 // presented in Japanese
)
·
Kentaro Someya
Mizuho Financial Group, Inc.
Tatsuto Fujii
Mizuho Financial Group, Inc.
Running an AI-native engineering org
·
(
Breakout stage
)
·
Fiona Fung
Anthropic
15:20 – 15:50
The capability curve
·
(
Main stage
)
·
Theo Chu
Anthropic
Rebuilding SaaS for AI: Where the done-for-you experience finally began
·
(
Breakout stage
 // presented in Japanese
)
·
Ryu Yokoji
freee K.K.
15:30 – 16:15
Build AI agents using Claude in Microsoft Foundry
·
(
Workshop
 // presented in Japanese
)
·
Madoka Chiyoda
Microsoft
Nobu Tanahashi
Microsoft
16:05 – 16:35
How NRI picks models with business-task benchmarks: A continuous eval loop for enterprise adoption
·
(
Main stage
 // presented in Japanese
)
·
Yuki Kitamura
Nomura Research Institute, Ltd.
Building with Claude on Google Cloud
·
(
Breakout stage
 // presented in Japanese
)
·
Ivan Nardini
Google Cloud
Kaz Sato
Google Cloud
16:30 – 17:15
Build a proactive agent workflow with Claude Code
·
(
Workshop
)
·
Ash Prabaker
Anthropic
Christian Ryan
Anthropic
16:50 – 17:20
Getting more out of the Claude Platform
·
(
Main stage
)
·
Brad Abrams
Anthropic
Rod Howarth
Anthropic
Toward human-on-the-loop: How Mercari is transforming our software development into AI-native
·
(
Breakout stage
 // presented in Japanese
)
·
Yu Nakai
Mercari, Inc.
17:30 – 18:15
The prompting playbook
·
(
Workshop
)
·
Hannah Moran
Anthropic
17:35 – 18:05
The democratization of software development, and the future of the Japanese community
·
(
Main stage
 // presented in Japanese
)
·
Junichiro Tsuji
Anthropic
18:00 – 20:00
Evening reception

Keynotes, demos, and conversations with the teams behind Claude. Recorded at Code w/ Claude 2026 Tokyo and ready to replay.