A live build from zero to deployed in thirty minutes. We'll build a feedback app spanning five roles and the full software lifecycle, using Claude and Google Cloud alongside subagents, MCP servers, and custom skills. You can test the finished app at the end of the session.

Demos and office hours run all day. Drop by for a demo between sessions. Sign up in advance for office hours. All times in Japan Standard Time (JST).

A note on language. Sessions run primarily in English with some in Japanese (marked on the agenda), and live simultaneous interpretation is available in both directions throughout the event. Office hours are held in English.

08:00 – 09:00
Check-in and breakfast
09:00 – 10:00
Opening keynote
·
(Main stage)
·
Angela Jiang
Anthropic
Cat Wu
Anthropic
Dianne Penn
Anthropic
Katelyn Lesse
Anthropic
10:00 – 10:30
Morning break
10:30 – 11:00
What's new in Claude Code
·
(
Main stage
)
·
Charmaine Lee
Anthropic
Memory and dreaming for self-learning agents
·
(
Breakout stage
)
·
Mahesh Murag
Anthropic
10:30 – 11:15
Picking the right model
·
(
Workshop
)
·
Rodrigo Olivares
Anthropic
11:15 – 11:45
The expanding toolkit
·
(
Breakout stage
)
·
Jake Dejno
Anthropic
11:30 – 12:15
Beyond the basics with Claude Code
·
(
Workshop
)
·
Sosuke Suzuki
Anthropic
12:00 – 12:30
How to get to production faster with Claude Managed Agents
·
(
Main stage
)
·
Jess Yan
Anthropic
Michael Cohen
Anthropic
Yusuke Kaji
Rakuten Group, Inc.
From "AI-assisted" to "AI-delegated": Redesigning the development process to standardize AI across the org
·
(
Breakout stage
 // presented in Japanese
)
·
Kohei Noguchi
CyberAgent, Inc. / MG-DX Inc.
12:30 – 14:00
Lunch
12:30 – 13:15
Stop babysitting your agents
·
(
Workshop
)
·
Sid Bidasaria
Anthropic
13:30 – 14:15
AI with Claude on AWS: From code to orchestration
·
(
Workshop
 // presented in Japanese
)
·
Kazuya Iwami
AWS
13:50 – 14:20
Rakuten's AI-nization: Autonomy × empowerment
·
(
Main stage
 // presented in Japanese
)
·
Yusuke Kaji
Rakuten Group, Inc.
The thinking lever
·
(
Breakout stage
)
·
Donny Greenberg
Anthropic
14:30 – 15:15
14:35 – 15:05
Building an AI-native engineering organization at Mizuho
·
(
Main stage
 // presented in Japanese
)
·
Kentaro Someya
Mizuho Financial Group, Inc.
Tatsuto Fujii
Mizuho Financial Group, Inc.
Running an AI-native engineering org
·
(
Breakout stage
)
·
Fiona Fung
Anthropic
15:20 – 15:50
The capability curve
·
(
Main stage
)
·
Theo Chu
Anthropic
Rebuilding SaaS for AI: Where the done-for-you experience finally began
·
(
Breakout stage
 // presented in Japanese
)
·
Ryu Yokoji
freee K.K.
15:30 – 16:15
Build AI agents using Claude in Microsoft Foundry
·
(
Workshop
 // presented in Japanese
)
·
Madoka Chiyoda
Microsoft
Nobu Tanahashi
Microsoft
16:05 – 16:35
How NRI picks models with business-task benchmarks: A continuous eval loop for enterprise adoption
·
(
Main stage
 // presented in Japanese
)
·
Yuki Kitamura
Nomura Research Institute, Ltd.
Building with Claude on Google Cloud
·
(
Breakout stage
 // presented in Japanese
)
·
Ivan Nardini
Google Cloud
Kaz Sato
Google Cloud
16:30 – 17:15
Build a proactive agent workflow with Claude Code
·
(
Workshop
)
·
Ash Prabaker
Anthropic
Christian Ryan
Anthropic
16:50 – 17:20
Getting more out of the Claude Platform
·
(
Main stage
)
·
Brad Abrams
Anthropic
Rod Howarth
Anthropic
Toward human-on-the-loop: How Mercari is transforming our software development into AI-native
·
(
Breakout stage
 // presented in Japanese
)
·
Yu Nakai
Mercari, Inc.
17:30 – 18:15
The prompting playbook
·
(
Workshop
)
·
Hannah Moran
Anthropic
17:35 – 18:05
The democratization of software development, and the future of the Japanese community
·
(
Main stage
 // presented in Japanese
)
·
Junichiro Tsuji
Anthropic
18:00 – 20:00
Evening reception

Keynotes, demos, and conversations with the teams behind Claude. Recorded at Code w/ Claude 2026 Tokyo and ready to replay.

Building with Claude on Google Cloud | Session | Code w/ Claude 2026