In 45 minutes you'll stand up Claude Code in Amazon Bedrock, teach it your team's conventions with CLAUDE.md, and turn your everyday workflows into reusable agent skills. You'll leave with a working, team-tuned agentic dev environment on Bedrock.

Demos and office hours run all day. Drop by for a demo between sessions. Sign up in advance for office hours. All times in Japan Standard Time (JST).

A note on language. Sessions run primarily in English with some in Japanese (marked on the agenda), and live simultaneous interpretation is available in both directions throughout the event. Office hours are held in English.

08:00 – 09:00
Check-in and breakfast
09:00 – 10:00
Opening keynote
·
(Main stage)
·
Angela Jiang
Anthropic
Cat Wu
Anthropic
Dianne Penn
Anthropic
Katelyn Lesse
Anthropic
10:00 – 10:30
Morning break
10:30 – 11:00
What's new in Claude Code
·
(
Main stage
)
·
Charmaine Lee
Anthropic
Memory and dreaming for self-learning agents
·
(
Breakout stage
)
·
Mahesh Murag
Anthropic
10:30 – 11:15
Picking the right model
·
(
Workshop
)
·
Rodrigo Olivares
Anthropic
11:15 – 11:45
The expanding toolkit
·
(
Breakout stage
)
·
Jake Dejno
Anthropic
11:30 – 12:15
Beyond the basics with Claude Code
·
(
Workshop
)
·
Sosuke Suzuki
Anthropic
12:00 – 12:30
How to get to production faster with Claude Managed Agents
·
(
Main stage
)
·
Jess Yan
Anthropic
Michael Cohen
Anthropic
Yusuke Kaji
Rakuten Group, Inc.
From "AI-assisted" to "AI-delegated": Redesigning the development process to standardize AI across the org
·
(
Breakout stage
 // presented in Japanese
)
·
Kohei Noguchi
CyberAgent, Inc. / MG-DX Inc.
12:30 – 14:00
Lunch
12:30 – 13:15
Stop babysitting your agents
·
(
Workshop
)
·
Sid Bidasaria
Anthropic
13:30 – 14:15
AI with Claude on AWS: From code to orchestration
·
(
Workshop
 // presented in Japanese
)
·
Kazuya Iwami
AWS
13:50 – 14:20
Rakuten's AI-nization: Autonomy × empowerment
·
(
Main stage
 // presented in Japanese
)
·
Yusuke Kaji
Rakuten Group, Inc.
The thinking lever
·
(
Breakout stage
)
·
Donny Greenberg
Anthropic
14:30 – 15:15
14:35 – 15:05
Building an AI-native engineering organization at Mizuho
·
(
Main stage
 // presented in Japanese
)
·
Kentaro Someya
Mizuho Financial Group, Inc.
Tatsuto Fujii
Mizuho Financial Group, Inc.
Running an AI-native engineering org
·
(
Breakout stage
)
·
Fiona Fung
Anthropic
15:20 – 15:50
The capability curve
·
(
Main stage
)
·
Theo Chu
Anthropic
Rebuilding SaaS for AI: Where the done-for-you experience finally began
·
(
Breakout stage
 // presented in Japanese
)
·
Ryu Yokoji
freee K.K.
15:30 – 16:15
Build AI agents using Claude in Microsoft Foundry
·
(
Workshop
 // presented in Japanese
)
·
Madoka Chiyoda
Microsoft
Nobu Tanahashi
Microsoft
16:05 – 16:35
How NRI picks models with business-task benchmarks: A continuous eval loop for enterprise adoption
·
(
Main stage
 // presented in Japanese
)
·
Yuki Kitamura
Nomura Research Institute, Ltd.
Building with Claude on Google Cloud
·
(
Breakout stage
 // presented in Japanese
)
·
Ivan Nardini
Google Cloud
Kaz Sato
Google Cloud
16:30 – 17:15
Build a proactive agent workflow with Claude Code
·
(
Workshop
)
·
Ash Prabaker
Anthropic
Christian Ryan
Anthropic
16:50 – 17:20
Getting more out of the Claude Platform
·
(
Main stage
)
·
Brad Abrams
Anthropic
Rod Howarth
Anthropic
Toward human-on-the-loop: How Mercari is transforming our software development into AI-native
·
(
Breakout stage
 // presented in Japanese
)
·
Yu Nakai
Mercari, Inc.
17:30 – 18:15
The prompting playbook
·
(
Workshop
)
·
Hannah Moran
Anthropic
17:35 – 18:05
The democratization of software development, and the future of the Japanese community
·
(
Main stage
 // presented in Japanese
)
·
Junichiro Tsuji
Anthropic
18:00 – 20:00
Evening reception

Keynotes, demos, and conversations with the teams behind Claude. Recorded at Code w/ Claude 2026 Tokyo and ready to replay.