CyberAgent has driven the adoption of AI agents, including Claude Code, across the organization without resorting to top-down mandates — preserving a culture where engineers choose for themselves. In this session, the tech lead of MG-DX shares how they redesigned their development process around AI as a default assumption, the agent and workflow architecture they built to move from "using AI" to "delegating to AI," and what those changes look like in the metrics.

Demos and office hours run all day. Drop by for a demo between sessions. Sign up in advance for office hours. All times in Japan Standard Time (JST).

A note on language. Sessions run primarily in English with some in Japanese (marked on the agenda), and live simultaneous interpretation is available in both directions throughout the event. Office hours are held in English.

08:00 – 09:00
Check-in and breakfast
09:00 – 10:00
Opening keynote
·
(Main stage)
·
Angela Jiang
Anthropic
Cat Wu
Anthropic
Dianne Penn
Anthropic
Katelyn Lesse
Anthropic
10:00 – 10:30
Morning break
10:30 – 11:00
What's new in Claude Code
·
(
Main stage
)
·
Charmaine Lee
Anthropic
Memory and dreaming for self-learning agents
·
(
Breakout stage
)
·
Mahesh Murag
Anthropic
10:30 – 11:15
Picking the right model
·
(
Workshop
)
·
Rodrigo Olivares
Anthropic
11:15 – 11:45
The expanding toolkit
·
(
Breakout stage
)
·
Jake Dejno
Anthropic
11:30 – 12:15
Beyond the basics with Claude Code
·
(
Workshop
)
·
Sosuke Suzuki
Anthropic
12:00 – 12:30
How to get to production faster with Claude Managed Agents
·
(
Main stage
)
·
Jess Yan
Anthropic
Michael Cohen
Anthropic
Yusuke Kaji
Rakuten Group, Inc.
From "AI-assisted" to "AI-delegated": Redesigning the development process to standardize AI across the org
·
(
Breakout stage
 // presented in Japanese
)
·
Kohei Noguchi
CyberAgent, Inc. / MG-DX Inc.
12:30 – 14:00
Lunch
12:30 – 13:15
Stop babysitting your agents
·
(
Workshop
)
·
Sid Bidasaria
Anthropic
13:30 – 14:15
AI with Claude on AWS: From code to orchestration
·
(
Workshop
 // presented in Japanese
)
·
Kazuya Iwami
AWS
13:50 – 14:20
Rakuten's AI-nization: Autonomy × empowerment
·
(
Main stage
 // presented in Japanese
)
·
Yusuke Kaji
Rakuten Group, Inc.
The thinking lever
·
(
Breakout stage
)
·
Donny Greenberg
Anthropic
14:30 – 15:15
14:35 – 15:05
Building an AI-native engineering organization at Mizuho
·
(
Main stage
 // presented in Japanese
)
·
Kentaro Someya
Mizuho Financial Group, Inc.
Tatsuto Fujii
Mizuho Financial Group, Inc.
Running an AI-native engineering org
·
(
Breakout stage
)
·
Fiona Fung
Anthropic
15:20 – 15:50
The capability curve
·
(
Main stage
)
·
Theo Chu
Anthropic
Rebuilding SaaS for AI: Where the done-for-you experience finally began
·
(
Breakout stage
 // presented in Japanese
)
·
Ryu Yokoji
freee K.K.
15:30 – 16:15
Build AI agents using Claude in Microsoft Foundry
·
(
Workshop
 // presented in Japanese
)
·
Madoka Chiyoda
Microsoft
Nobu Tanahashi
Microsoft
16:05 – 16:35
How NRI picks models with business-task benchmarks: A continuous eval loop for enterprise adoption
·
(
Main stage
 // presented in Japanese
)
·
Yuki Kitamura
Nomura Research Institute, Ltd.
Building with Claude on Google Cloud
·
(
Breakout stage
 // presented in Japanese
)
·
Ivan Nardini
Google Cloud
Kaz Sato
Google Cloud
16:30 – 17:15
Build a proactive agent workflow with Claude Code
·
(
Workshop
)
·
Ash Prabaker
Anthropic
Christian Ryan
Anthropic
16:50 – 17:20
Getting more out of the Claude Platform
·
(
Main stage
)
·
Brad Abrams
Anthropic
Rod Howarth
Anthropic
Toward human-on-the-loop: How Mercari is transforming our software development into AI-native
·
(
Breakout stage
 // presented in Japanese
)
·
Yu Nakai
Mercari, Inc.
17:30 – 18:15
The prompting playbook
·
(
Workshop
)
·
Hannah Moran
Anthropic
17:35 – 18:05
The democratization of software development, and the future of the Japanese community
·
(
Main stage
 // presented in Japanese
)
·
Junichiro Tsuji
Anthropic
18:00 – 20:00
Evening reception

Keynotes, demos, and conversations with the teams behind Claude. Recorded at Code w/ Claude 2026 Tokyo and ready to replay.