The barrier to building software has fallen, and the real constraint has moved from "can you code?" to "can you put the problem into words?" Drawing on the global Built with Opus hackathon, where four of the top five winners weren't professional developers, and on how companies are adopting AI both top-down and bottom-up, Jun Tsuji closes Day 1 with what this shift means for Japan and how to get more involved in the Japanese Claude Community.

Demos and office hours run all day. Drop by for a demo between sessions. Sign up in advance for office hours. All times in Japan Standard Time (JST).

A note on language. Sessions run primarily in English with some in Japanese (marked on the agenda), and live simultaneous interpretation is available in both directions throughout the event. Office hours are held in English.

08:00 – 09:00
Check-in and breakfast
09:00 – 10:00
Opening keynote
·
(Main stage)
·
Angela Jiang
Anthropic
Cat Wu
Anthropic
Dianne Penn
Anthropic
Katelyn Lesse
Anthropic
10:00 – 10:30
Morning break
10:30 – 11:00
What's new in Claude Code
·
(
Main stage
)
·
Charmaine Lee
Anthropic
Memory and dreaming for self-learning agents
·
(
Breakout stage
)
·
Mahesh Murag
Anthropic
10:30 – 11:15
Picking the right model
·
(
Workshop
)
·
Rodrigo Olivares
Anthropic
11:15 – 11:45
The expanding toolkit
·
(
Breakout stage
)
·
Jake Dejno
Anthropic
11:30 – 12:15
Beyond the basics with Claude Code
·
(
Workshop
)
·
Sosuke Suzuki
Anthropic
12:00 – 12:30
How to get to production faster with Claude Managed Agents
·
(
Main stage
)
·
Jess Yan
Anthropic
Michael Cohen
Anthropic
Yusuke Kaji
Rakuten Group, Inc.
From "AI-assisted" to "AI-delegated": Redesigning the development process to standardize AI across the org
·
(
Breakout stage
 // presented in Japanese
)
·
Kohei Noguchi
CyberAgent, Inc. / MG-DX Inc.
12:30 – 14:00
Lunch
12:30 – 13:15
Stop babysitting your agents
·
(
Workshop
)
·
Sid Bidasaria
Anthropic
13:30 – 14:15
AI with Claude on AWS: From code to orchestration
·
(
Workshop
 // presented in Japanese
)
·
Kazuya Iwami
AWS
13:50 – 14:20
Rakuten's AI-nization: Autonomy × empowerment
·
(
Main stage
 // presented in Japanese
)
·
Yusuke Kaji
Rakuten Group, Inc.
The thinking lever
·
(
Breakout stage
)
·
Donny Greenberg
Anthropic
14:30 – 15:15
14:35 – 15:05
Building an AI-native engineering organization at Mizuho
·
(
Main stage
 // presented in Japanese
)
·
Kentaro Someya
Mizuho Financial Group, Inc.
Tatsuto Fujii
Mizuho Financial Group, Inc.
Running an AI-native engineering org
·
(
Breakout stage
)
·
Fiona Fung
Anthropic
15:20 – 15:50
The capability curve
·
(
Main stage
)
·
Theo Chu
Anthropic
Rebuilding SaaS for AI: Where the done-for-you experience finally began
·
(
Breakout stage
 // presented in Japanese
)
·
Ryu Yokoji
freee K.K.
15:30 – 16:15
Build AI agents using Claude in Microsoft Foundry
·
(
Workshop
 // presented in Japanese
)
·
Madoka Chiyoda
Microsoft
Nobu Tanahashi
Microsoft
16:05 – 16:35
How NRI picks models with business-task benchmarks: A continuous eval loop for enterprise adoption
·
(
Main stage
 // presented in Japanese
)
·
Yuki Kitamura
Nomura Research Institute, Ltd.
Building with Claude on Google Cloud
·
(
Breakout stage
 // presented in Japanese
)
·
Ivan Nardini
Google Cloud
Kaz Sato
Google Cloud
16:30 – 17:15
Build a proactive agent workflow with Claude Code
·
(
Workshop
)
·
Ash Prabaker
Anthropic
Christian Ryan
Anthropic
16:50 – 17:20
Getting more out of the Claude Platform
·
(
Main stage
)
·
Brad Abrams
Anthropic
Rod Howarth
Anthropic
Toward human-on-the-loop: How Mercari is transforming our software development into AI-native
·
(
Breakout stage
 // presented in Japanese
)
·
Yu Nakai
Mercari, Inc.
17:30 – 18:15
The prompting playbook
·
(
Workshop
)
·
Hannah Moran
Anthropic
17:35 – 18:05
The democratization of software development, and the future of the Japanese community
·
(
Main stage
 // presented in Japanese
)
·
Junichiro Tsuji
Anthropic
18:00 – 20:00
Evening reception

Keynotes, demos, and conversations with the teams behind Claude. Recorded at Code w/ Claude 2026 Tokyo and ready to replay.