Head-to-head agent build-off on a shared game harness. Build an agent, submit runs, watch scores and a live game feed stream to the leaderboard on the big screen. Can you build the top-performing agent in the room?
Demos and office hours run all day. Drop by for a demo between sessions. Sign up in advance for office hours. All times in Japan Standard Time (JST).
A note on language. Sessions run primarily in English with some in Japanese (marked on the agenda), and live simultaneous interpretation is available in both directions throughout the event. Office hours are held in English.
08:30 – 09:30
Check-in and breakfast
09:30 – 09:45
morning sessions
10:00 – 10:30
Building AI-native across industries with NTT, Mizuho and Mercari
·
(
Founder stage
)
·
Carlos Donderis
Mercari
Takashi Ebihara
NTT Inc
Tatsuto Fujii
Mizuho Financial Group, Inc.
What happens when domain experts can finally build
·
(
Builder stage
)
·
Jason Tangen
University of Queensland
10:00 – 10:45
10:45 – 11:15
From Claude prototype to production: How Myrealtrip builds and ships AI workflows
·
(
Founder stage
)
·
Wonjin Hur
Myrealtrip
Code for loved ones: Building customized software to bypass language barriers with my girlfriend
·
(
Builder stage
)
·
Siyuan Yan (Matt)
Kyushu University
11:00 – 11:45
11:30 – 12:00
The 1% problem: How domain expertise + Claude let a 2-person team hit #1 on a global classification benchmark
·
(
Founder stage
)
·
Gahee Seo
Federation
How to integrate Claude into your daily life
·
(
Builder stage
// presented in Japanese
)
·
Yuta Hayashi
Determinant, Inc.
12:00 – 12:45
11:45 – 13:30
Lunch
afternoon sessions
13:00 – 13:45
13:15 – 13:45
The last mile is the spec
·
(
Founder stage
// presented in Japanese
)
·
Hitoshi Tsuyuki
Tsukumo Labs Inc.
Sumiki Hori
Tsukumo Labs Inc.
Same model, three different worlds: Japan, India, Australia
·
(
Builder stage
)
·
Jason Bigman
Anthropic
Rye Smith
Spruik Co.
Sumeet Doshi
HaemoLink
Yuta Hayashi
Determinant, Inc.
14:00 – 14:30
Code less, query more with sub-agents and data
·
(
Founder stage
// presented in Japanese
)
·
Kenta Yamamoto
primeNumber Inc.
How I built a legal platform for 280 million people at the Claude Code Hackathon
·
(
Builder stage
)
·
Ilham Firdausi Putra
Pasal.id
14:00 – 14:45
Tool, skill, or subagent? Decomposing an agent that outgrew its prompt
·
(
Workshop
)
·
Karan Sampath
Anthropic
14:45 – 15:15
Manager 11: How I finally shipped my dream football management game with Claude
·
(
Founder stage
)
·
Rye Smith
Spruik Co.
15:00 – 15:45
15:30 – 16:00
Evening
15:45 – 18:00
Closing reception
Keynotes, demos, and conversations with the teams behind Claude. Recorded at Code w/ Claude 2026 Tokyo and ready to replay.