Every time you close a session, your agent loses everything it learned. In this workshop, you'll wire persistent memory onto a Claude agent and then use Dreaming to batch-consolidate past transcripts into structured recall. By the end of the 45 minutes, you'll have an agent that remembers across sessions and you'll know how to set this up for your own agents.

Demos and office hours run all day. Drop by for a demo between sessions. Sign up in advance for office hours. All times in Japan Standard Time (JST).

A note on language. Sessions run primarily in English with some in Japanese (marked on the agenda), and live simultaneous interpretation is available in both directions throughout the event. Office hours are held in English.

08:30 – 09:30
Check-in and breakfast
09:30 – 09:45
Community general session
·
(Founder stage)
·
Boris Cherny
Anthropic
10:00 – 10:30
Building AI-native across industries with NTT, Mizuho and Mercari
·
(
Founder stage
)
·
Carlos Donderis
Mercari
Takashi Ebihara
NTT Inc
Tatsuto Fujii
Mizuho Financial Group, Inc.
What happens when domain experts can finally build
·
(
Builder stage
)
·
Jason Tangen
University of Queensland
10:00 – 10:45
How we Claude Code
·
(
Workshop
)
·
Jason Schwartz
Anthropic
11:00 – 11:45
Ship your first Managed Agent
·
(
Workshop
)
·
Koki Yoshida
Anthropic
11:30 – 12:00
How to integrate Claude into your daily life
·
(
Builder stage
 // presented in Japanese
)
·
Yuta Hayashi
Determinant, Inc.
12:00 – 12:45
Agents that remember
·
(
Workshop
)
·
Sam Jiang
Anthropic
11:45 – 13:30
Lunch
13:00 – 13:45
13:15 – 13:45
The last mile is the spec
·
(
Founder stage
 // presented in Japanese
)
·
Hitoshi Tsuyuki
Tsukumo Labs Inc.
Sumiki Hori
Tsukumo Labs Inc.
Same model, three different worlds: Japan, India, Australia
·
(
Builder stage
)
·
Jason Bigman
Anthropic
Rye Smith
Spruik Co.
Sumeet Doshi
HaemoLink
Yuta Hayashi
Determinant, Inc.
14:00 – 14:30
Code less, query more with sub-agents and data
·
(
Founder stage
 // presented in Japanese
)
·
Kenta Yamamoto
primeNumber Inc.
14:00 – 14:45
14:45 – 15:15
15:00 – 15:45
Agent Battle: Mine the most diamonds in 45 minutes
·
(
Workshop
)
·
Liam Plambeck
Anthropic
15:30 – 16:00
Rewriting Bun in Rust
·
(
Founder stage
)
·
Jarred Sumner
Anthropic
15:45 – 18:00
Closing reception

Keynotes, demos, and conversations with the teams behind Claude. Recorded at Code w/ Claude 2026 Tokyo and ready to replay.