Leaders from NTT, Mizuho, and Mercari compare what building AI native looks like across telecommunications, banking, and consumer commerce. The conversation covers where each company placed its first serious bet, what it took to get from pilots to production, and the bets coming next.

Demos and office hours run all day. Drop by for a demo between sessions. Sign up in advance for office hours. All times in Japan Standard Time (JST).

A note on language. Sessions run primarily in English with some in Japanese (marked on the agenda), and live simultaneous interpretation is available in both directions throughout the event. Office hours are held in English.

08:30 – 09:30
Check-in and breakfast
09:30 – 09:45
Community general session
·
(Founder stage)
·
Boris Cherny
Anthropic
10:00 – 10:30
Building AI-native across industries with NTT, Mizuho and Mercari
·
(
Founder stage
)
·
Carlos Donderis
Mercari
Takashi Ebihara
NTT Inc
Tatsuto Fujii
Mizuho Financial Group, Inc.
What happens when domain experts can finally build
·
(
Builder stage
)
·
Jason Tangen
University of Queensland
10:00 – 10:45
How we Claude Code
·
(
Workshop
)
·
Jason Schwartz
Anthropic
11:00 – 11:45
Ship your first Managed Agent
·
(
Workshop
)
·
Koki Yoshida
Anthropic
11:30 – 12:00
How to integrate Claude into your daily life
·
(
Builder stage
 // presented in Japanese
)
·
Yuta Hayashi
Determinant, Inc.
12:00 – 12:45
Agents that remember
·
(
Workshop
)
·
Sam Jiang
Anthropic
11:45 – 13:30
Lunch
13:00 – 13:45
13:15 – 13:45
The last mile is the spec
·
(
Founder stage
 // presented in Japanese
)
·
Hitoshi Tsuyuki
Tsukumo Labs Inc.
Sumiki Hori
Tsukumo Labs Inc.
Same model, three different worlds: Japan, India, Australia
·
(
Builder stage
)
·
Jason Bigman
Anthropic
Rye Smith
Spruik Co.
Sumeet Doshi
HaemoLink
Yuta Hayashi
Determinant, Inc.
14:00 – 14:30
Code less, query more with sub-agents and data
·
(
Founder stage
 // presented in Japanese
)
·
Kenta Yamamoto
primeNumber Inc.
14:00 – 14:45
14:45 – 15:15
15:00 – 15:45
Agent Battle: Mine the most diamonds in 45 minutes
·
(
Workshop
)
·
Liam Plambeck
Anthropic
15:30 – 16:00
Rewriting Bun in Rust
·
(
Founder stage
)
·
Jarred Sumner
Anthropic
15:45 – 18:00
Closing reception

Keynotes, demos, and conversations with the teams behind Claude. Recorded at Code w/ Claude 2026 Tokyo and ready to replay.