Every minute a doctor can't find blood a life is at risk. Sumeet will share how he went from seeing this crisis to shipping HaemoLink — a real mobile app currently in active pilot with doctors — completely solo, with Claude as his build partner.

Demos and office hours run all day. Drop by for a demo between sessions. Sign up in advance for office hours. All times in Japan Standard Time (JST).

A note on language. Sessions run primarily in English with some in Japanese (marked on the agenda), and live simultaneous interpretation is available in both directions throughout the event. Office hours are held in English.

08:30 – 09:30
Check-in and breakfast
09:30 – 09:45
Community general session
·
(Founder stage)
·
Boris Cherny
Anthropic
10:00 – 10:30
Building AI-native across industries with NTT, Mizuho and Mercari
·
(
Founder stage
)
·
Carlos Donderis
Mercari
Takashi Ebihara
NTT Inc
Tatsuto Fujii
Mizuho Financial Group, Inc.
What happens when domain experts can finally build
·
(
Builder stage
)
·
Jason Tangen
University of Queensland
10:00 – 10:45
How we Claude Code
·
(
Workshop
)
·
Jason Schwartz
Anthropic
11:00 – 11:45
Ship your first Managed Agent
·
(
Workshop
)
·
Koki Yoshida
Anthropic
11:30 – 12:00
How to integrate Claude into your daily life
·
(
Builder stage
 // presented in Japanese
)
·
Yuta Hayashi
Determinant, Inc.
12:00 – 12:45
Agents that remember
·
(
Workshop
)
·
Sam Jiang
Anthropic
11:45 – 13:30
Lunch
13:00 – 13:45
13:15 – 13:45
The last mile is the spec
·
(
Founder stage
 // presented in Japanese
)
·
Hitoshi Tsuyuki
Tsukumo Labs Inc.
Sumiki Hori
Tsukumo Labs Inc.
Same model, three different worlds: Japan, India, Australia
·
(
Builder stage
)
·
Jason Bigman
Anthropic
Rye Smith
Spruik Co.
Sumeet Doshi
HaemoLink
Yuta Hayashi
Determinant, Inc.
14:00 – 14:30
Code less, query more with sub-agents and data
·
(
Founder stage
 // presented in Japanese
)
·
Kenta Yamamoto
primeNumber Inc.
14:00 – 14:45
14:45 – 15:15
15:00 – 15:45
Agent Battle: Mine the most diamonds in 45 minutes
·
(
Workshop
)
·
Liam Plambeck
Anthropic
15:30 – 16:00
Rewriting Bun in Rust
·
(
Founder stage
)
·
Jarred Sumner
Anthropic
15:45 – 18:00
Closing reception

Keynotes, demos, and conversations with the teams behind Claude. Recorded at Code w/ Claude 2026 Tokyo and ready to replay.