How a solo builder used Claude to create an app to enable him and his girlfriend to bypass language barriers and learn each others' languages.
Demos and office hours run all day. Drop by for a demo between sessions. Sign up in advance for office hours. All times in Japan Standard Time (JST).
A note on language. Sessions run primarily in English with some in Japanese (marked on the agenda), and live simultaneous interpretation is available in both directions throughout the event. Office hours are held in English.
08:30 – 09:30
Check-in and breakfast
09:30 – 09:45
morning sessions
10:00 – 10:30
Building AI-native across industries with NTT, Mizuho and Mercari
·
(
Founder stage
)
·
Carlos Donderis
Mercari
Takashi Ebihara
NTT Inc
Tatsuto Fujii
Mizuho Financial Group, Inc.
What happens when domain experts can finally build
·
(
Builder stage
)
·
Jason Tangen
University of Queensland
10:00 – 10:45
10:45 – 11:15
From Claude prototype to production: How Myrealtrip builds and ships AI workflows
·
(
Founder stage
)
·
Wonjin Hur
Myrealtrip
Code for loved ones: Building customized software to bypass language barriers with my girlfriend
·
(
Builder stage
)
·
Siyuan Yan (Matt)
Kyushu University
11:00 – 11:45
11:30 – 12:00
The 1% problem: How domain expertise + Claude let a 2-person team hit #1 on a global classification benchmark
·
(
Founder stage
)
·
Gahee Seo
Federation
How to integrate Claude into your daily life
·
(
Builder stage
// presented in Japanese
)
·
Yuta Hayashi
Determinant, Inc.
12:00 – 12:45
11:45 – 13:30
Lunch
afternoon sessions
13:00 – 13:45
13:15 – 13:45
The last mile is the spec
·
(
Founder stage
// presented in Japanese
)
·
Hitoshi Tsuyuki
Tsukumo Labs Inc.
Sumiki Hori
Tsukumo Labs Inc.
Same model, three different worlds: Japan, India, Australia
·
(
Builder stage
)
·
Jason Bigman
Anthropic
Rye Smith
Spruik Co.
Sumeet Doshi
HaemoLink
Yuta Hayashi
Determinant, Inc.
14:00 – 14:30
Code less, query more with sub-agents and data
·
(
Founder stage
// presented in Japanese
)
·
Kenta Yamamoto
primeNumber Inc.
How I built a legal platform for 280 million people at the Claude Code Hackathon
·
(
Builder stage
)
·
Ilham Firdausi Putra
Pasal.id
14:00 – 14:45
Tool, skill, or subagent? Decomposing an agent that outgrew its prompt
·
(
Workshop
)
·
Karan Sampath
Anthropic
14:45 – 15:15
Manager 11: How I finally shipped my dream football management game with Claude
·
(
Founder stage
)
·
Rye Smith
Spruik Co.
15:00 – 15:45
15:30 – 16:00
Evening
15:45 – 18:00
Closing reception
Keynotes, demos, and conversations with the teams behind Claude. Recorded at Code w/ Claude 2026 Tokyo and ready to replay.