Kenta Yamamoto, Chief Innovation Officer and Co-Founder at primeNumber, has an engineering background but no time to write code as a business lead. He went all in on Claude Code sub-agents for 30 days and found the real unlock wasn't the agent, it was the data layer feeding it. He shares an Orchestrator + Sub-agent pattern that scales beyond coding, plus an honest log of wins and misses.

Demos and office hours run all day. Drop by for a demo between sessions. Sign up in advance for office hours. All times in Japan Standard Time (JST).

A note on language. Sessions run primarily in English with some in Japanese (marked on the agenda), and live simultaneous interpretation is available in both directions throughout the event. Office hours are held in English.

08:30 – 09:30
Check-in and breakfast
09:30 – 09:45
Community general session
·
(Founder stage)
·
Boris Cherny
Anthropic
10:00 – 10:30
Building AI-native across industries with NTT, Mizuho and Mercari
·
(
Founder stage
)
·
Carlos Donderis
Mercari
Takashi Ebihara
NTT Inc
Tatsuto Fujii
Mizuho Financial Group, Inc.
What happens when domain experts can finally build
·
(
Builder stage
)
·
Jason Tangen
University of Queensland
10:00 – 10:45
How we Claude Code
·
(
Workshop
)
·
Jason Schwartz
Anthropic
11:00 – 11:45
Ship your first Managed Agent
·
(
Workshop
)
·
Koki Yoshida
Anthropic
11:30 – 12:00
How to integrate Claude into your daily life
·
(
Builder stage
 // presented in Japanese
)
·
Yuta Hayashi
Determinant, Inc.
12:00 – 12:45
Agents that remember
·
(
Workshop
)
·
Sam Jiang
Anthropic
11:45 – 13:30
Lunch
13:00 – 13:45
13:15 – 13:45
The last mile is the spec
·
(
Founder stage
 // presented in Japanese
)
·
Hitoshi Tsuyuki
Tsukumo Labs Inc.
Sumiki Hori
Tsukumo Labs Inc.
Same model, three different worlds: Japan, India, Australia
·
(
Builder stage
)
·
Jason Bigman
Anthropic
Rye Smith
Spruik Co.
Sumeet Doshi
HaemoLink
Yuta Hayashi
Determinant, Inc.
14:00 – 14:30
Code less, query more with sub-agents and data
·
(
Founder stage
 // presented in Japanese
)
·
Kenta Yamamoto
primeNumber Inc.
14:00 – 14:45
14:45 – 15:15
15:00 – 15:45
Agent Battle: Mine the most diamonds in 45 minutes
·
(
Workshop
)
·
Liam Plambeck
Anthropic
15:30 – 16:00
Rewriting Bun in Rust
·
(
Founder stage
)
·
Jarred Sumner
Anthropic
15:45 – 18:00
Closing reception

Keynotes, demos, and conversations with the teams behind Claude. Recorded at Code w/ Claude 2026 Tokyo and ready to replay.