A cognitive science professor with 20 years of research in expertise, decision-making, and learning used Claude Code to ship three production tools in six months. This talk is about what happens when deep domain knowledge meets AI-native tooling, and why the next wave of AI products will come from people who've spent decades understanding the problem.

Demos and office hours run all day. Drop by for a demo between sessions. Sign up in advance for office hours. All times in Japan Standard Time (JST).

A note on language. Sessions run primarily in English with some in Japanese (marked on the agenda), and live simultaneous interpretation is available in both directions throughout the event. Office hours are held in English.

08:30 – 09:30
Check-in and breakfast
09:30 – 09:45
Community general session
·
(Founder stage)
·
Boris Cherny
Anthropic
10:00 – 10:30
Building AI-native across industries with NTT, Mizuho and Mercari
·
(
Founder stage
)
·
Carlos Donderis
Mercari
Takashi Ebihara
NTT Inc
Tatsuto Fujii
Mizuho Financial Group, Inc.
What happens when domain experts can finally build
·
(
Builder stage
)
·
Jason Tangen
University of Queensland
10:00 – 10:45
How we Claude Code
·
(
Workshop
)
·
Jason Schwartz
Anthropic
11:00 – 11:45
Ship your first Managed Agent
·
(
Workshop
)
·
Koki Yoshida
Anthropic
11:30 – 12:00
How to integrate Claude into your daily life
·
(
Builder stage
 // presented in Japanese
)
·
Yuta Hayashi
Determinant, Inc.
12:00 – 12:45
Agents that remember
·
(
Workshop
)
·
Sam Jiang
Anthropic
11:45 – 13:30
Lunch
13:00 – 13:45
13:15 – 13:45
The last mile is the spec
·
(
Founder stage
 // presented in Japanese
)
·
Hitoshi Tsuyuki
Tsukumo Labs Inc.
Sumiki Hori
Tsukumo Labs Inc.
Same model, three different worlds: Japan, India, Australia
·
(
Builder stage
)
·
Jason Bigman
Anthropic
Rye Smith
Spruik Co.
Sumeet Doshi
HaemoLink
Yuta Hayashi
Determinant, Inc.
14:00 – 14:30
Code less, query more with sub-agents and data
·
(
Founder stage
 // presented in Japanese
)
·
Kenta Yamamoto
primeNumber Inc.
14:00 – 14:45
14:45 – 15:15
15:00 – 15:45
Agent Battle: Mine the most diamonds in 45 minutes
·
(
Workshop
)
·
Liam Plambeck
Anthropic
15:30 – 16:00
Rewriting Bun in Rust
·
(
Founder stage
)
·
Jarred Sumner
Anthropic
15:45 – 18:00
Closing reception

Keynotes, demos, and conversations with the teams behind Claude. Recorded at Code w/ Claude 2026 Tokyo and ready to replay.