Built rubric-driven replayable eval system from real user projects giving quality/cost/latency/error/token signals in <6 hours per model change. Evolved into dev flywheel powered by real user dissatisfaction signals.
Demos and office hours run all day. Drop by for a demo between sessions. Sign up in advance for office hours. All times in Japan Standard Time (JST).
A note on language. Sessions run primarily in English with some in Japanese (marked on the agenda), and live simultaneous interpretation is available in both directions throughout the event. Office hours are held in English.
08:30 – 09:30
Check-in and breakfast
09:30 – 09:45
morning sessions
10:00 – 10:30
Building AI-native across industries with NTT, Mizuho and Mercari
·
(
Founder stage
)
·
Carlos Donderis
Mercari
Takashi Ebihara
NTT Inc
Tatsuto Fujii
Mizuho Financial Group, Inc.
What happens when domain experts can finally build
·
(
Builder stage
)
·
Jason Tangen
University of Queensland
10:00 – 10:45
10:45 – 11:15
From Claude prototype to production: How Myrealtrip builds and ships AI workflows
·
(
Founder stage
)
·
Wonjin Hur
Myrealtrip
Code for loved ones: Building customized software to bypass language barriers with my girlfriend
·
(
Builder stage
)
·
Siyuan Yan (Matt)
Kyushu University
11:00 – 11:45
11:30 – 12:00
The 1% problem: How domain expertise + Claude let a 2-person team hit #1 on a global classification benchmark
·
(
Founder stage
)
·
Gahee Seo
Federation
How to integrate Claude into your daily life
·
(
Builder stage
// presented in Japanese
)
·
Yuta Hayashi
Determinant, Inc.
12:00 – 12:45
11:45 – 13:30
Lunch
afternoon sessions
13:00 – 13:45
13:15 – 13:45
The last mile is the spec
·
(
Founder stage
// presented in Japanese
)
·
Hitoshi Tsuyuki
Tsukumo Labs Inc.
Sumiki Hori
Tsukumo Labs Inc.
Same model, three different worlds: Japan, India, Australia
·
(
Builder stage
)
·
Jason Bigman
Anthropic
Rye Smith
Spruik Co.
Sumeet Doshi
HaemoLink
Yuta Hayashi
Determinant, Inc.
14:00 – 14:30
Code less, query more with sub-agents and data
·
(
Founder stage
// presented in Japanese
)
·
Kenta Yamamoto
primeNumber Inc.
How I built a legal platform for 280 million people at the Claude Code Hackathon
·
(
Builder stage
)
·
Ilham Firdausi Putra
Pasal.id
14:00 – 14:45
Tool, skill, or subagent? Decomposing an agent that outgrew its prompt
·
(
Workshop
)
·
Karan Sampath
Anthropic
14:45 – 15:15
Manager 11: How I finally shipped my dream football management game with Claude
·
(
Founder stage
)
·
Rye Smith
Spruik Co.
15:00 – 15:45
15:30 – 16:00
Evening
15:45 – 18:00
Closing reception
Keynotes, demos, and conversations with the teams behind Claude. Recorded at Code w/ Claude 2026 Tokyo and ready to replay.