Federation's CEO & founder shares how a 2-person team hit #1 on Alibaba's global HS classification benchmark in trade compliance, where one wrong answer costs millions and where domain expertise creates a moat foundation models alone can't cross, built on Claude.

Demos and office hours run all day. Drop by for a demo between sessions. Sign up in advance for office hours. All times in Japan Standard Time (JST).

A note on language. Sessions run primarily in English with some in Japanese (marked on the agenda), and live simultaneous interpretation is available in both directions throughout the event. Office hours are held in English.

08:30 – 09:30
Check-in and breakfast
09:30 – 09:45
Community general session
·
(Founder stage)
·
Boris Cherny
Anthropic
10:00 – 10:30
Building AI-native across industries with NTT, Mizuho and Mercari
·
(
Founder stage
)
·
Carlos Donderis
Mercari
Takashi Ebihara
NTT Inc
Tatsuto Fujii
Mizuho Financial Group, Inc.
What happens when domain experts can finally build
·
(
Builder stage
)
·
Jason Tangen
University of Queensland
10:00 – 10:45
How we Claude Code
·
(
Workshop
)
·
Jason Schwartz
Anthropic
11:00 – 11:45
Ship your first Managed Agent
·
(
Workshop
)
·
Koki Yoshida
Anthropic
11:30 – 12:00
How to integrate Claude into your daily life
·
(
Builder stage
 // presented in Japanese
)
·
Yuta Hayashi
Determinant, Inc.
12:00 – 12:45
Agents that remember
·
(
Workshop
)
·
Sam Jiang
Anthropic
11:45 – 13:30
Lunch
13:00 – 13:45
13:15 – 13:45
The last mile is the spec
·
(
Founder stage
 // presented in Japanese
)
·
Hitoshi Tsuyuki
Tsukumo Labs Inc.
Sumiki Hori
Tsukumo Labs Inc.
Same model, three different worlds: Japan, India, Australia
·
(
Builder stage
)
·
Jason Bigman
Anthropic
Rye Smith
Spruik Co.
Sumeet Doshi
HaemoLink
Yuta Hayashi
Determinant, Inc.
14:00 – 14:30
Code less, query more with sub-agents and data
·
(
Founder stage
 // presented in Japanese
)
·
Kenta Yamamoto
primeNumber Inc.
14:00 – 14:45
14:45 – 15:15
15:00 – 15:45
Agent Battle: Mine the most diamonds in 45 minutes
·
(
Workshop
)
·
Liam Plambeck
Anthropic
15:30 – 16:00
Rewriting Bun in Rust
·
(
Founder stage
)
·
Jarred Sumner
Anthropic
15:45 – 18:00
Closing reception

Keynotes, demos, and conversations with the teams behind Claude. Recorded at Code w/ Claude 2026 Tokyo and ready to replay.

The 1% problem: How domain expertise + Claude let a 2-person team hit #1 on a global classification benchmark | Session | Code w/ Claude 2026