See how Anthropic engineers actually use Claude Code day to day. You'll configure a real repo the way we do internally: project context files, custom commands, hooks, and subagents. Then run the same task stock versus tuned and see the difference for yourself.

Demos and office hours run all day. Drop by for a demo between sessions. Sign up in advance for office hours. All times in Japan Standard Time (JST).

A note on language. Sessions run primarily in English with some in Japanese (marked on the agenda), and live simultaneous interpretation is available in both directions throughout the event. Office hours are held in English.

08:30 – 09:30
Check-in and breakfast
09:30 – 09:45
Community general session
·
(Founder stage)
·
Boris Cherny
Anthropic
10:00 – 10:30
Building AI-native across industries with NTT, Mizuho and Mercari
·
(
Founder stage
)
·
Carlos Donderis
Mercari
Takashi Ebihara
NTT Inc
Tatsuto Fujii
Mizuho Financial Group, Inc.
What happens when domain experts can finally build
·
(
Builder stage
)
·
Jason Tangen
University of Queensland
10:00 – 10:45
How we Claude Code
·
(
Workshop
)
·
Jason Schwartz
Anthropic
11:00 – 11:45
Ship your first Managed Agent
·
(
Workshop
)
·
Koki Yoshida
Anthropic
11:30 – 12:00
How to integrate Claude into your daily life
·
(
Builder stage
 // presented in Japanese
)
·
Yuta Hayashi
Determinant, Inc.
12:00 – 12:45
Agents that remember
·
(
Workshop
)
·
Sam Jiang
Anthropic
11:45 – 13:30
Lunch
13:00 – 13:45
13:15 – 13:45
The last mile is the spec
·
(
Founder stage
 // presented in Japanese
)
·
Hitoshi Tsuyuki
Tsukumo Labs Inc.
Sumiki Hori
Tsukumo Labs Inc.
Same model, three different worlds: Japan, India, Australia
·
(
Builder stage
)
·
Jason Bigman
Anthropic
Rye Smith
Spruik Co.
Sumeet Doshi
HaemoLink
Yuta Hayashi
Determinant, Inc.
14:00 – 14:30
Code less, query more with sub-agents and data
·
(
Founder stage
 // presented in Japanese
)
·
Kenta Yamamoto
primeNumber Inc.
14:00 – 14:45
14:45 – 15:15
15:00 – 15:45
Agent Battle: Mine the most diamonds in 45 minutes
·
(
Workshop
)
·
Liam Plambeck
Anthropic
15:30 – 16:00
Rewriting Bun in Rust
·
(
Founder stage
)
·
Jarred Sumner
Anthropic
15:45 – 18:00
Closing reception

Keynotes, demos, and conversations with the teams behind Claude. Recorded at Code w/ Claude 2026 Tokyo and ready to replay.