Claude を使ってプロダクト開発のプロセスをどこまで自動化できるかをお話しします。AI 時代に溢れる情報への不安を乗り越え、目の前のプロダクトに活かすための実践的な知見を共有します。
Demos and office hours run all day. Drop by for a demo between sessions. Sign up in advance for office hours. All times in Japan Standard Time (JST).
A note on language. Sessions run primarily in English with some in Japanese (marked on the agenda), and live simultaneous interpretation is available in both directions throughout the event. Office hours are held in English.
08:30 – 09:30
Check-in and breakfast
09:30 – 09:45
morning sessions
10:00 – 10:30
Building AI-native across industries with NTT, Mizuho and Mercari
·
(
Founder stage
)
·
Carlos Donderis
Mercari
Takashi Ebihara
NTT Inc
Tatsuto Fujii
Mizuho Financial Group, Inc.
What happens when domain experts can finally build
·
(
Builder stage
)
·
Jason Tangen
University of Queensland
10:00 – 10:45
10:45 – 11:15
From Claude prototype to production: How Myrealtrip builds and ships AI workflows
·
(
Founder stage
)
·
Wonjin Hur
Myrealtrip
Code for loved ones: Building customized software to bypass language barriers with my girlfriend
·
(
Builder stage
)
·
Siyuan Yan (Matt)
Kyushu University
11:00 – 11:45
11:30 – 12:00
The 1% problem: How domain expertise + Claude let a 2-person team hit #1 on a global classification benchmark
·
(
Founder stage
)
·
Gahee Seo
Federation
How to integrate Claude into your daily life
·
(
Builder stage
// presented in Japanese
)
·
Yuta Hayashi
Determinant, Inc.
12:00 – 12:45
11:45 – 13:30
Lunch
afternoon sessions
13:00 – 13:45
13:15 – 13:45
The last mile is the spec
·
(
Founder stage
// presented in Japanese
)
·
Hitoshi Tsuyuki
Tsukumo Labs Inc.
Sumiki Hori
Tsukumo Labs Inc.
Same model, three different worlds: Japan, India, Australia
·
(
Builder stage
)
·
Jason Bigman
Anthropic
Rye Smith
Spruik Co.
Sumeet Doshi
HaemoLink
Yuta Hayashi
Determinant, Inc.
14:00 – 14:30
Code less, query more with sub-agents and data
·
(
Founder stage
// presented in Japanese
)
·
Kenta Yamamoto
primeNumber Inc.
How I built a legal platform for 280 million people at the Claude Code Hackathon
·
(
Builder stage
)
·
Ilham Firdausi Putra
Pasal.id
14:00 – 14:45
Tool, skill, or subagent? Decomposing an agent that outgrew its prompt
·
(
Workshop
)
·
Karan Sampath
Anthropic
14:45 – 15:15
Manager 11: How I finally shipped my dream football management game with Claude
·
(
Founder stage
)
·
Rye Smith
Spruik Co.
15:00 – 15:45
15:30 – 16:00
Evening
15:45 – 18:00
Closing reception
Keynotes, demos, and conversations with the teams behind Claude. Recorded at Code w/ Claude 2026 Tokyo and ready to replay.