Manager 11 is a football management game Rye Smith first dreamed up as a teenager and kept returning to for years, until Claude made it real. This is the honest story of how one founder used AI to build a complex, living game from vision to shipped product, covering the UI/UX decisions, the technical engine underneath, and what building with Claude actually feels like day to day.

Demos and office hours run all day. Drop by for a demo between sessions. Sign up in advance for office hours. All times in Japan Standard Time (JST).

A note on language. Sessions run primarily in English with some in Japanese (marked on the agenda), and live simultaneous interpretation is available in both directions throughout the event. Office hours are held in English.

08:30 – 09:30
Check-in and breakfast
09:30 – 09:45
Community general session
·
(Founder stage)
·
Boris Cherny
Anthropic
10:00 – 10:30
Building AI-native across industries with NTT, Mizuho and Mercari
·
(
Founder stage
)
·
Carlos Donderis
Mercari
Takashi Ebihara
NTT Inc
Tatsuto Fujii
Mizuho Financial Group, Inc.
What happens when domain experts can finally build
·
(
Builder stage
)
·
Jason Tangen
University of Queensland
10:00 – 10:45
How we Claude Code
·
(
Workshop
)
·
Jason Schwartz
Anthropic
11:00 – 11:45
Ship your first Managed Agent
·
(
Workshop
)
·
Koki Yoshida
Anthropic
11:30 – 12:00
How to integrate Claude into your daily life
·
(
Builder stage
 // presented in Japanese
)
·
Yuta Hayashi
Determinant, Inc.
12:00 – 12:45
Agents that remember
·
(
Workshop
)
·
Sam Jiang
Anthropic
11:45 – 13:30
Lunch
13:00 – 13:45
13:15 – 13:45
The last mile is the spec
·
(
Founder stage
 // presented in Japanese
)
·
Hitoshi Tsuyuki
Tsukumo Labs Inc.
Sumiki Hori
Tsukumo Labs Inc.
Same model, three different worlds: Japan, India, Australia
·
(
Builder stage
)
·
Jason Bigman
Anthropic
Rye Smith
Spruik Co.
Sumeet Doshi
HaemoLink
Yuta Hayashi
Determinant, Inc.
14:00 – 14:30
Code less, query more with sub-agents and data
·
(
Founder stage
 // presented in Japanese
)
·
Kenta Yamamoto
primeNumber Inc.
14:00 – 14:45
14:45 – 15:15
15:00 – 15:45
Agent Battle: Mine the most diamonds in 45 minutes
·
(
Workshop
)
·
Liam Plambeck
Anthropic
15:30 – 16:00
Rewriting Bun in Rust
·
(
Founder stage
)
·
Jarred Sumner
Anthropic
15:45 – 18:00
Closing reception

Keynotes, demos, and conversations with the teams behind Claude. Recorded at Code w/ Claude 2026 Tokyo and ready to replay.