Using airline refund fee calculation as a case study, Myrealtrip and AICX will share how we solved the latency, consistency, and testability problems that surfaced when the LLM was asked to handle the math. We will then extend the same lens to teams — and discuss what an AI-native operating model looks like when the bottleneck is no longer writing code, but deciding what to ship.

Demos and office hours run all day. Drop by for a demo between sessions. Sign up in advance for office hours. All times in Japan Standard Time (JST).

A note on language. Sessions run primarily in English with some in Japanese (marked on the agenda), and live simultaneous interpretation is available in both directions throughout the event. Office hours are held in English.

08:30 – 09:30
Check-in and breakfast
09:30 – 09:45
Community general session
·
(Founder stage)
·
Boris Cherny
Anthropic
10:00 – 10:30
Building AI-native across industries with NTT, Mizuho and Mercari
·
(
Founder stage
)
·
Carlos Donderis
Mercari
Takashi Ebihara
NTT Inc
Tatsuto Fujii
Mizuho Financial Group, Inc.
What happens when domain experts can finally build
·
(
Builder stage
)
·
Jason Tangen
University of Queensland
10:00 – 10:45
How we Claude Code
·
(
Workshop
)
·
Jason Schwartz
Anthropic
11:00 – 11:45
Ship your first Managed Agent
·
(
Workshop
)
·
Koki Yoshida
Anthropic
11:30 – 12:00
How to integrate Claude into your daily life
·
(
Builder stage
 // presented in Japanese
)
·
Yuta Hayashi
Determinant, Inc.
12:00 – 12:45
Agents that remember
·
(
Workshop
)
·
Sam Jiang
Anthropic
11:45 – 13:30
Lunch
13:00 – 13:45
13:15 – 13:45
The last mile is the spec
·
(
Founder stage
 // presented in Japanese
)
·
Hitoshi Tsuyuki
Tsukumo Labs Inc.
Sumiki Hori
Tsukumo Labs Inc.
Same model, three different worlds: Japan, India, Australia
·
(
Builder stage
)
·
Jason Bigman
Anthropic
Rye Smith
Spruik Co.
Sumeet Doshi
HaemoLink
Yuta Hayashi
Determinant, Inc.
14:00 – 14:30
Code less, query more with sub-agents and data
·
(
Founder stage
 // presented in Japanese
)
·
Kenta Yamamoto
primeNumber Inc.
14:00 – 14:45
14:45 – 15:15
15:00 – 15:45
Agent Battle: Mine the most diamonds in 45 minutes
·
(
Workshop
)
·
Liam Plambeck
Anthropic
15:30 – 16:00
Rewriting Bun in Rust
·
(
Founder stage
)
·
Jarred Sumner
Anthropic
15:45 – 18:00
Closing reception

Keynotes, demos, and conversations with the teams behind Claude. Recorded at Code w/ Claude 2026 Tokyo and ready to replay.