Demos and office hours run all day. Drop by for a demo between sessions. Sign up in advance for office hours. All times in Japan Standard Time (JST).

A note on language. Sessions run primarily in English with some in Japanese (marked on the agenda), and live simultaneous interpretation is available in both directions throughout the event. Office hours are held in English.

08:30 – 09:30
Check-in and breakfast
09:30 – 09:45
Community general session
·
(Founder stage)
·
Boris Cherny
Anthropic
10:00 – 10:30
Building AI-native across industries with NTT, Mizuho and Mercari
·
(
Founder stage
)
·
Carlos Donderis
Mercari
Takashi Ebihara
NTT Inc
Tatsuto Fujii
Mizuho Financial Group, Inc.
What happens when domain experts can finally build
·
(
Builder stage
)
·
Jason Tangen
University of Queensland
10:00 – 10:45
How we Claude Code
·
(
Workshop
)
·
Jason Schwartz
Anthropic
11:00 – 11:45
Ship your first Managed Agent
·
(
Workshop
)
·
Koki Yoshida
Anthropic
11:30 – 12:00
How to integrate Claude into your daily life
·
(
Builder stage
 // presented in Japanese
)
·
Yuta Hayashi
Determinant, Inc.
12:00 – 12:45
Agents that remember
·
(
Workshop
)
·
Sam Jiang
Anthropic
11:45 – 13:30
Lunch
13:00 – 13:45
13:15 – 13:45
The last mile is the spec
·
(
Founder stage
 // presented in Japanese
)
·
Hitoshi Tsuyuki
Tsukumo Labs Inc.
Sumiki Hori
Tsukumo Labs Inc.
Same model, three different worlds: Japan, India, Australia
·
(
Builder stage
)
·
Jason Bigman
Anthropic
Rye Smith
Spruik Co.
Sumeet Doshi
HaemoLink
Yuta Hayashi
Determinant, Inc.
14:00 – 14:30
Code less, query more with sub-agents and data
·
(
Founder stage
 // presented in Japanese
)
·
Kenta Yamamoto
primeNumber Inc.
14:00 – 14:45
14:45 – 15:15
15:00 – 15:45
Agent Battle: Mine the most diamonds in 45 minutes
·
(
Workshop
)
·
Liam Plambeck
Anthropic
15:30 – 16:00
Rewriting Bun in Rust
·
(
Founder stage
)
·
Jarred Sumner
Anthropic
15:45 – 18:00
Closing reception

Keynotes, demos, and conversations with the teams behind Claude. Recorded at Code w/ Claude 2026 Tokyo and ready to replay.

Community general session | Session | Code w/ Claude 2026