Jarred Sumner, Creator of Bun, walks through why and how his team rewrote Bun to Rust, using dynamic workflows in Claude Code.
Demos and office hours run all day. Drop by for a demo between sessions. Sign up in advance for office hours. All times in Japan Standard Time (JST).
A note on language. Sessions run primarily in English with some in Japanese (marked on the agenda), and live simultaneous interpretation is available in both directions throughout the event. Office hours are held in English.
08:30 – 09:30
Check-in and breakfast
09:30 – 09:45
morning sessions
10:00 – 10:30
Building AI-native across industries with NTT, Mizuho and Mercari
·
(
Founder stage
)
·
Carlos Donderis
Mercari
Takashi Ebihara
NTT Inc
Tatsuto Fujii
Mizuho Financial Group, Inc.
What happens when domain experts can finally build
·
(
Builder stage
)
·
Jason Tangen
University of Queensland
10:00 – 10:45
10:45 – 11:15
From Claude prototype to production: How Myrealtrip builds and ships AI workflows
·
(
Founder stage
)
·
Wonjin Hur
Myrealtrip
Code for loved ones: Building customized software to bypass language barriers with my girlfriend
·
(
Builder stage
)
·
Siyuan Yan (Matt)
Kyushu University
11:00 – 11:45
11:30 – 12:00
The 1% problem: How domain expertise + Claude let a 2-person team hit #1 on a global classification benchmark
·
(
Founder stage
)
·
Gahee Seo
Federation
How to integrate Claude into your daily life
·
(
Builder stage
// presented in Japanese
)
·
Yuta Hayashi
Determinant, Inc.
12:00 – 12:45
11:45 – 13:30
Lunch
afternoon sessions
13:00 – 13:45
13:15 – 13:45
The last mile is the spec
·
(
Founder stage
// presented in Japanese
)
·
Hitoshi Tsuyuki
Tsukumo Labs Inc.
Sumiki Hori
Tsukumo Labs Inc.
Same model, three different worlds: Japan, India, Australia
·
(
Builder stage
)
·
Jason Bigman
Anthropic
Rye Smith
Spruik Co.
Sumeet Doshi
HaemoLink
Yuta Hayashi
Determinant, Inc.
14:00 – 14:30
Code less, query more with sub-agents and data
·
(
Founder stage
// presented in Japanese
)
·
Kenta Yamamoto
primeNumber Inc.
How I built a legal platform for 280 million people at the Claude Code Hackathon
·
(
Builder stage
)
·
Ilham Firdausi Putra
Pasal.id
14:00 – 14:45
Tool, skill, or subagent? Decomposing an agent that outgrew its prompt
·
(
Workshop
)
·
Karan Sampath
Anthropic
14:45 – 15:15
Manager 11: How I finally shipped my dream football management game with Claude
·
(
Founder stage
)
·
Rye Smith
Spruik Co.
15:00 – 15:45
15:30 – 16:00
Evening
15:45 – 18:00
Closing reception
Keynotes, demos, and conversations with the teams behind Claude. Recorded at Code w/ Claude 2026 Tokyo and ready to replay.