Claude is identical in Tokyo, Mumbai, and Melbourne, but what gets built with it looks completely different. Three builders who anchor their local Claude communities compare ground truth from their scenes: who's actually building, what's taking off in each region, what's still missing, and what should get built next. A bilingual conversation in Japanese and English, moderated by Anthropic's Head of Community.

Demos and office hours run all day. Drop by for a demo between sessions. Sign up in advance for office hours. All times in Japan Standard Time (JST).

A note on language. Sessions run primarily in English with some in Japanese (marked on the agenda), and live simultaneous interpretation is available in both directions throughout the event. Office hours are held in English.

08:30 – 09:30
Check-in and breakfast
09:30 – 09:45
Community general session
·
(Founder stage)
·
Boris Cherny
Anthropic
10:00 – 10:30
Building AI-native across industries with NTT, Mizuho and Mercari
·
(
Founder stage
)
·
Carlos Donderis
Mercari
Takashi Ebihara
NTT Inc
Tatsuto Fujii
Mizuho Financial Group, Inc.
What happens when domain experts can finally build
·
(
Builder stage
)
·
Jason Tangen
University of Queensland
10:00 – 10:45
How we Claude Code
·
(
Workshop
)
·
Jason Schwartz
Anthropic
11:00 – 11:45
Ship your first Managed Agent
·
(
Workshop
)
·
Koki Yoshida
Anthropic
11:30 – 12:00
How to integrate Claude into your daily life
·
(
Builder stage
 // presented in Japanese
)
·
Yuta Hayashi
Determinant, Inc.
12:00 – 12:45
Agents that remember
·
(
Workshop
)
·
Sam Jiang
Anthropic
11:45 – 13:30
Lunch
13:00 – 13:45
13:15 – 13:45
The last mile is the spec
·
(
Founder stage
 // presented in Japanese
)
·
Hitoshi Tsuyuki
Tsukumo Labs Inc.
Sumiki Hori
Tsukumo Labs Inc.
Same model, three different worlds: Japan, India, Australia
·
(
Builder stage
)
·
Jason Bigman
Anthropic
Rye Smith
Spruik Co.
Sumeet Doshi
HaemoLink
Yuta Hayashi
Determinant, Inc.
14:00 – 14:30
Code less, query more with sub-agents and data
·
(
Founder stage
 // presented in Japanese
)
·
Kenta Yamamoto
primeNumber Inc.
14:00 – 14:45
14:45 – 15:15
15:00 – 15:45
Agent Battle: Mine the most diamonds in 45 minutes
·
(
Workshop
)
·
Liam Plambeck
Anthropic
15:30 – 16:00
Rewriting Bun in Rust
·
(
Founder stage
)
·
Jarred Sumner
Anthropic
15:45 – 18:00
Closing reception

Keynotes, demos, and conversations with the teams behind Claude. Recorded at Code w/ Claude 2026 Tokyo and ready to replay.