Build and ship a working incident-investigator agent on Anthropic's Managed Agents platform: define an Agent, Environment, and Session, stream events, and wire up custom tools, all in six functions. You'll leave with a running agent, the mental model for the server-side loop, and a roadmap to production features like subagents, vaults, and memory.

Demos and office hours run all day. Drop by for a demo between sessions. Sign up in advance for office hours. All times in Japan Standard Time (JST).

A note on language. Sessions run primarily in English with some in Japanese (marked on the agenda), and live simultaneous interpretation is available in both directions throughout the event. Office hours are held in English.

08:30 – 09:30
Check-in and breakfast
09:30 – 09:45
Community general session
·
(Founder stage)
·
Boris Cherny
Anthropic
10:00 – 10:30
Building AI-native across industries with NTT, Mizuho and Mercari
·
(
Founder stage
)
·
Carlos Donderis
Mercari
Takashi Ebihara
NTT Inc
Tatsuto Fujii
Mizuho Financial Group, Inc.
What happens when domain experts can finally build
·
(
Builder stage
)
·
Jason Tangen
University of Queensland
10:00 – 10:45
How we Claude Code
·
(
Workshop
)
·
Jason Schwartz
Anthropic
11:00 – 11:45
Ship your first Managed Agent
·
(
Workshop
)
·
Koki Yoshida
Anthropic
11:30 – 12:00
How to integrate Claude into your daily life
·
(
Builder stage
 // presented in Japanese
)
·
Yuta Hayashi
Determinant, Inc.
12:00 – 12:45
Agents that remember
·
(
Workshop
)
·
Sam Jiang
Anthropic
11:45 – 13:30
Lunch
13:00 – 13:45
13:15 – 13:45
The last mile is the spec
·
(
Founder stage
 // presented in Japanese
)
·
Hitoshi Tsuyuki
Tsukumo Labs Inc.
Sumiki Hori
Tsukumo Labs Inc.
Same model, three different worlds: Japan, India, Australia
·
(
Builder stage
)
·
Jason Bigman
Anthropic
Rye Smith
Spruik Co.
Sumeet Doshi
HaemoLink
Yuta Hayashi
Determinant, Inc.
14:00 – 14:30
Code less, query more with sub-agents and data
·
(
Founder stage
 // presented in Japanese
)
·
Kenta Yamamoto
primeNumber Inc.
14:00 – 14:45
14:45 – 15:15
15:00 – 15:45
Agent Battle: Mine the most diamonds in 45 minutes
·
(
Workshop
)
·
Liam Plambeck
Anthropic
15:30 – 16:00
Rewriting Bun in Rust
·
(
Founder stage
)
·
Jarred Sumner
Anthropic
15:45 – 18:00
Closing reception

Keynotes, demos, and conversations with the teams behind Claude. Recorded at Code w/ Claude 2026 Tokyo and ready to replay.

Ship your first Managed Agent | Session | Code w/ Claude 2026