After six months of enterprise AI work in Japan, Tsukumo Labs keeps hitting one wall. They turn opt-in desktop traces into reviewed specs that run as Claude-powered agents, and the hard part is segmenting noisy, cross-app activity into stable patterns. For most Claude-powered products, the bottleneck isn't the model or the harness, it's the missing observation layer upstream of every prompt.

Demos and office hours run all day. Drop by for a demo between sessions. Sign up in advance for office hours. All times in Japan Standard Time (JST).

A note on language. Sessions run primarily in English with some in Japanese (marked on the agenda), and live simultaneous interpretation is available in both directions throughout the event. Office hours are held in English.

08:30 – 09:30
Check-in and breakfast
09:30 – 09:45
Community general session
·
(Founder stage)
·
Boris Cherny
Anthropic
10:00 – 10:30
Building AI-native across industries with NTT, Mizuho and Mercari
·
(
Founder stage
)
·
Carlos Donderis
Mercari
Takashi Ebihara
NTT Inc
Tatsuto Fujii
Mizuho Financial Group, Inc.
What happens when domain experts can finally build
·
(
Builder stage
)
·
Jason Tangen
University of Queensland
10:00 – 10:45
How we Claude Code
·
(
Workshop
)
·
Jason Schwartz
Anthropic
11:00 – 11:45
Ship your first Managed Agent
·
(
Workshop
)
·
Koki Yoshida
Anthropic
11:30 – 12:00
How to integrate Claude into your daily life
·
(
Builder stage
 // presented in Japanese
)
·
Yuta Hayashi
Determinant, Inc.
12:00 – 12:45
Agents that remember
·
(
Workshop
)
·
Sam Jiang
Anthropic
11:45 – 13:30
Lunch
13:00 – 13:45
13:15 – 13:45
The last mile is the spec
·
(
Founder stage
 // presented in Japanese
)
·
Hitoshi Tsuyuki
Tsukumo Labs Inc.
Sumiki Hori
Tsukumo Labs Inc.
Same model, three different worlds: Japan, India, Australia
·
(
Builder stage
)
·
Jason Bigman
Anthropic
Rye Smith
Spruik Co.
Sumeet Doshi
HaemoLink
Yuta Hayashi
Determinant, Inc.
14:00 – 14:30
Code less, query more with sub-agents and data
·
(
Founder stage
 // presented in Japanese
)
·
Kenta Yamamoto
primeNumber Inc.
14:00 – 14:45
14:45 – 15:15
15:00 – 15:45
Agent Battle: Mine the most diamonds in 45 minutes
·
(
Workshop
)
·
Liam Plambeck
Anthropic
15:30 – 16:00
Rewriting Bun in Rust
·
(
Founder stage
)
·
Jarred Sumner
Anthropic
15:45 – 18:00
Closing reception

Keynotes, demos, and conversations with the teams behind Claude. Recorded at Code w/ Claude 2026 Tokyo and ready to replay.