When does logic belong in a tool, a skill, or a subagent? You'll learn the decision framework by doing: inherit a 402-line inventory agent, decompose it live on Claude Managed Agents, and run evals after every change to see what flips.
Demos and office hours run all day. Drop by for a demo between sessions. Sign up in advance for office hours. All times in Japan Standard Time (JST).
A note on language. Sessions run primarily in English with some in Japanese (marked on the agenda), and live simultaneous interpretation is available in both directions throughout the event. Office hours are held in English.
08:30 – 09:30
Check-in and breakfast
09:30 – 09:45
morning sessions
10:00 – 10:30
Building AI-native across industries with NTT, Mizuho and Mercari
·
(
Founder stage
)
·
Carlos Donderis
Mercari
Takashi Ebihara
NTT Inc
Tatsuto Fujii
Mizuho Financial Group, Inc.
What happens when domain experts can finally build
·
(
Builder stage
)
·
Jason Tangen
University of Queensland
10:00 – 10:45
10:45 – 11:15
From Claude prototype to production: How Myrealtrip builds and ships AI workflows
·
(
Founder stage
)
·
Wonjin Hur
Myrealtrip
Code for loved ones: Building customized software to bypass language barriers with my girlfriend
·
(
Builder stage
)
·
Siyuan Yan (Matt)
Kyushu University
11:00 – 11:45
11:30 – 12:00
The 1% problem: How domain expertise + Claude let a 2-person team hit #1 on a global classification benchmark
·
(
Founder stage
)
·
Gahee Seo
Federation
How to integrate Claude into your daily life
·
(
Builder stage
// presented in Japanese
)
·
Yuta Hayashi
Determinant, Inc.
12:00 – 12:45
11:45 – 13:30
Lunch
afternoon sessions
13:00 – 13:45
13:15 – 13:45
The last mile is the spec
·
(
Founder stage
// presented in Japanese
)
·
Hitoshi Tsuyuki
Tsukumo Labs Inc.
Sumiki Hori
Tsukumo Labs Inc.
Same model, three different worlds: Japan, India, Australia
·
(
Builder stage
)
·
Jason Bigman
Anthropic
Rye Smith
Spruik Co.
Sumeet Doshi
HaemoLink
Yuta Hayashi
Determinant, Inc.
14:00 – 14:30
Code less, query more with sub-agents and data
·
(
Founder stage
// presented in Japanese
)
·
Kenta Yamamoto
primeNumber Inc.
How I built a legal platform for 280 million people at the Claude Code Hackathon
·
(
Builder stage
)
·
Ilham Firdausi Putra
Pasal.id
14:00 – 14:45
Tool, skill, or subagent? Decomposing an agent that outgrew its prompt
·
(
Workshop
)
·
Karan Sampath
Anthropic
14:45 – 15:15
Manager 11: How I finally shipped my dream football management game with Claude
·
(
Founder stage
)
·
Rye Smith
Spruik Co.
15:00 – 15:45
15:30 – 16:00
Evening
15:45 – 18:00
Closing reception
Keynotes, demos, and conversations with the teams behind Claude. Recorded at Code w/ Claude 2026 Tokyo and ready to replay.