freee is rebuilding its product from the ground up to become the SaaS that AI finds easiest to use — so back-office work finishes itself and only the outcome reaches the customer. Co-Founder & CAIO Ryu Yokoji walks through the design philosophy behind freee-mcp (released as official OSS), the guardrails that let AI fully run core operations like accounting and payroll, and the shift of customers becoming builders.

Demos and office hours run all day. Drop by for a demo between sessions. Sign up in advance for office hours. All times in Japan Standard Time (JST).

A note on language. Sessions run primarily in English with some in Japanese (marked on the agenda), and live simultaneous interpretation is available in both directions throughout the event. Office hours are held in English.

08:00 – 09:00
Check-in and breakfast
09:00 – 10:00
Opening keynote
·
(Main stage)
·
Angela Jiang
Anthropic
Cat Wu
Anthropic
Dianne Penn
Anthropic
Katelyn Lesse
Anthropic
10:00 – 10:30
Morning break
10:30 – 11:00
What's new in Claude Code
·
(
Main stage
)
·
Charmaine Lee
Anthropic
Memory and dreaming for self-learning agents
·
(
Breakout stage
)
·
Mahesh Murag
Anthropic
10:30 – 11:15
Picking the right model
·
(
Workshop
)
·
Rodrigo Olivares
Anthropic
11:15 – 11:45
The expanding toolkit
·
(
Breakout stage
)
·
Jake Dejno
Anthropic
11:30 – 12:15
Beyond the basics with Claude Code
·
(
Workshop
)
·
Sosuke Suzuki
Anthropic
12:00 – 12:30
How to get to production faster with Claude Managed Agents
·
(
Main stage
)
·
Jess Yan
Anthropic
Michael Cohen
Anthropic
Yusuke Kaji
Rakuten Group, Inc.
From "AI-assisted" to "AI-delegated": Redesigning the development process to standardize AI across the org
·
(
Breakout stage
 // presented in Japanese
)
·
Kohei Noguchi
CyberAgent, Inc. / MG-DX Inc.
12:30 – 14:00
Lunch
12:30 – 13:15
Stop babysitting your agents
·
(
Workshop
)
·
Sid Bidasaria
Anthropic
13:30 – 14:15
AI with Claude on AWS: From code to orchestration
·
(
Workshop
 // presented in Japanese
)
·
Kazuya Iwami
AWS
13:50 – 14:20
Rakuten's AI-nization: Autonomy × empowerment
·
(
Main stage
 // presented in Japanese
)
·
Yusuke Kaji
Rakuten Group, Inc.
The thinking lever
·
(
Breakout stage
)
·
Donny Greenberg
Anthropic
14:30 – 15:15
14:35 – 15:05
Building an AI-native engineering organization at Mizuho
·
(
Main stage
 // presented in Japanese
)
·
Kentaro Someya
Mizuho Financial Group, Inc.
Tatsuto Fujii
Mizuho Financial Group, Inc.
Running an AI-native engineering org
·
(
Breakout stage
)
·
Fiona Fung
Anthropic
15:20 – 15:50
The capability curve
·
(
Main stage
)
·
Theo Chu
Anthropic
Rebuilding SaaS for AI: Where the done-for-you experience finally began
·
(
Breakout stage
 // presented in Japanese
)
·
Ryu Yokoji
freee K.K.
15:30 – 16:15
Build AI agents using Claude in Microsoft Foundry
·
(
Workshop
 // presented in Japanese
)
·
Madoka Chiyoda
Microsoft
Nobu Tanahashi
Microsoft
16:05 – 16:35
How NRI picks models with business-task benchmarks: A continuous eval loop for enterprise adoption
·
(
Main stage
 // presented in Japanese
)
·
Yuki Kitamura
Nomura Research Institute, Ltd.
Building with Claude on Google Cloud
·
(
Breakout stage
 // presented in Japanese
)
·
Ivan Nardini
Google Cloud
Kaz Sato
Google Cloud
16:30 – 17:15
Build a proactive agent workflow with Claude Code
·
(
Workshop
)
·
Ash Prabaker
Anthropic
Christian Ryan
Anthropic
16:50 – 17:20
Getting more out of the Claude Platform
·
(
Main stage
)
·
Brad Abrams
Anthropic
Rod Howarth
Anthropic
Toward human-on-the-loop: How Mercari is transforming our software development into AI-native
·
(
Breakout stage
 // presented in Japanese
)
·
Yu Nakai
Mercari, Inc.
17:30 – 18:15
The prompting playbook
·
(
Workshop
)
·
Hannah Moran
Anthropic
17:35 – 18:05
The democratization of software development, and the future of the Japanese community
·
(
Main stage
 // presented in Japanese
)
·
Junichiro Tsuji
Anthropic
18:00 – 20:00
Evening reception

Keynotes, demos, and conversations with the teams behind Claude. Recorded at Code w/ Claude 2026 Tokyo and ready to replay.