Building agents used to mean spending development cycles on secure infrastructure, state management, permissioning, and reworking your agent loops for every model upgrade. Managed Agents, on the Claude Platform, now handles that layer for you. This session covers the fundamentals of building and deploying a production-grade agent, and you'll hear firsthand how Rakuten is using Managed Agents to power their work.

Demos and office hours run all day. Drop by for a demo between sessions. Sign up in advance for office hours. All times in Japan Standard Time (JST).

A note on language. Sessions run primarily in English with some in Japanese (marked on the agenda), and live simultaneous interpretation is available in both directions throughout the event. Office hours are held in English.

08:00 – 09:00
Check-in and breakfast
09:00 – 10:00
Opening keynote
·
(Main stage)
·
Angela Jiang
Anthropic
Cat Wu
Anthropic
Dianne Penn
Anthropic
Katelyn Lesse
Anthropic
10:00 – 10:30
Morning break
10:30 – 11:00
What's new in Claude Code
·
(
Main stage
)
·
Charmaine Lee
Anthropic
Memory and dreaming for self-learning agents
·
(
Breakout stage
)
·
Mahesh Murag
Anthropic
10:30 – 11:15
Picking the right model
·
(
Workshop
)
·
Rodrigo Olivares
Anthropic
11:15 – 11:45
The expanding toolkit
·
(
Breakout stage
)
·
Jake Dejno
Anthropic
11:30 – 12:15
Beyond the basics with Claude Code
·
(
Workshop
)
·
Sosuke Suzuki
Anthropic
12:00 – 12:30
How to get to production faster with Claude Managed Agents
·
(
Main stage
)
·
Jess Yan
Anthropic
Michael Cohen
Anthropic
Yusuke Kaji
Rakuten Group, Inc.
From "AI-assisted" to "AI-delegated": Redesigning the development process to standardize AI across the org
·
(
Breakout stage
 // presented in Japanese
)
·
Kohei Noguchi
CyberAgent, Inc. / MG-DX Inc.
12:30 – 14:00
Lunch
12:30 – 13:15
Stop babysitting your agents
·
(
Workshop
)
·
Sid Bidasaria
Anthropic
13:30 – 14:15
AI with Claude on AWS: From code to orchestration
·
(
Workshop
 // presented in Japanese
)
·
Kazuya Iwami
AWS
13:50 – 14:20
Rakuten's AI-nization: Autonomy × empowerment
·
(
Main stage
 // presented in Japanese
)
·
Yusuke Kaji
Rakuten Group, Inc.
The thinking lever
·
(
Breakout stage
)
·
Donny Greenberg
Anthropic
14:30 – 15:15
14:35 – 15:05
Building an AI-native engineering organization at Mizuho
·
(
Main stage
 // presented in Japanese
)
·
Kentaro Someya
Mizuho Financial Group, Inc.
Tatsuto Fujii
Mizuho Financial Group, Inc.
Running an AI-native engineering org
·
(
Breakout stage
)
·
Fiona Fung
Anthropic
15:20 – 15:50
The capability curve
·
(
Main stage
)
·
Theo Chu
Anthropic
Rebuilding SaaS for AI: Where the done-for-you experience finally began
·
(
Breakout stage
 // presented in Japanese
)
·
Ryu Yokoji
freee K.K.
15:30 – 16:15
Build AI agents using Claude in Microsoft Foundry
·
(
Workshop
 // presented in Japanese
)
·
Madoka Chiyoda
Microsoft
Nobu Tanahashi
Microsoft
16:05 – 16:35
How NRI picks models with business-task benchmarks: A continuous eval loop for enterprise adoption
·
(
Main stage
 // presented in Japanese
)
·
Yuki Kitamura
Nomura Research Institute, Ltd.
Building with Claude on Google Cloud
·
(
Breakout stage
 // presented in Japanese
)
·
Ivan Nardini
Google Cloud
Kaz Sato
Google Cloud
16:30 – 17:15
Build a proactive agent workflow with Claude Code
·
(
Workshop
)
·
Ash Prabaker
Anthropic
Christian Ryan
Anthropic
16:50 – 17:20
Getting more out of the Claude Platform
·
(
Main stage
)
·
Brad Abrams
Anthropic
Rod Howarth
Anthropic
Toward human-on-the-loop: How Mercari is transforming our software development into AI-native
·
(
Breakout stage
 // presented in Japanese
)
·
Yu Nakai
Mercari, Inc.
17:30 – 18:15
The prompting playbook
·
(
Workshop
)
·
Hannah Moran
Anthropic
17:35 – 18:05
The democratization of software development, and the future of the Japanese community
·
(
Main stage
 // presented in Japanese
)
·
Junichiro Tsuji
Anthropic
18:00 – 20:00
Evening reception

Keynotes, demos, and conversations with the teams behind Claude. Recorded at Code w/ Claude 2026 Tokyo and ready to replay.

How to get to production faster with Claude Managed Agents | Session | Code w/ Claude 2026