Cut cost, manage context, boost intelligence. In this session, we'll show you how to put our latest platform capabilities to work. Through live demos you'll see what great prompt caching looks like, learn to keep context lean for long-running agents with tool search, programmatic tool calling, and compaction, and use the advisor strategy for a cost-effective intelligence boost.

Demos and office hours run all day. Drop by for a demo between sessions. Sign up in advance for office hours. All times in Japan Standard Time (JST).

A note on language. Sessions run primarily in English with some in Japanese (marked on the agenda), and live simultaneous interpretation is available in both directions throughout the event. Office hours are held in English.

08:00 – 09:00
Check-in and breakfast
09:00 – 10:00
Opening keynote
·
(Main stage)
·
Angela Jiang
Anthropic
Cat Wu
Anthropic
Dianne Penn
Anthropic
Katelyn Lesse
Anthropic
10:00 – 10:30
Morning break
10:30 – 11:00
What's new in Claude Code
·
(
Main stage
)
·
Charmaine Lee
Anthropic
Memory and dreaming for self-learning agents
·
(
Breakout stage
)
·
Mahesh Murag
Anthropic
10:30 – 11:15
Picking the right model
·
(
Workshop
)
·
Rodrigo Olivares
Anthropic
11:15 – 11:45
The expanding toolkit
·
(
Breakout stage
)
·
Jake Dejno
Anthropic
11:30 – 12:15
Beyond the basics with Claude Code
·
(
Workshop
)
·
Sosuke Suzuki
Anthropic
12:00 – 12:30
How to get to production faster with Claude Managed Agents
·
(
Main stage
)
·
Jess Yan
Anthropic
Michael Cohen
Anthropic
Yusuke Kaji
Rakuten Group, Inc.
From "AI-assisted" to "AI-delegated": Redesigning the development process to standardize AI across the org
·
(
Breakout stage
 // presented in Japanese
)
·
Kohei Noguchi
CyberAgent, Inc. / MG-DX Inc.
12:30 – 14:00
Lunch
12:30 – 13:15
Stop babysitting your agents
·
(
Workshop
)
·
Sid Bidasaria
Anthropic
13:30 – 14:15
AI with Claude on AWS: From code to orchestration
·
(
Workshop
 // presented in Japanese
)
·
Kazuya Iwami
AWS
13:50 – 14:20
Rakuten's AI-nization: Autonomy × empowerment
·
(
Main stage
 // presented in Japanese
)
·
Yusuke Kaji
Rakuten Group, Inc.
The thinking lever
·
(
Breakout stage
)
·
Donny Greenberg
Anthropic
14:30 – 15:15
14:35 – 15:05
Building an AI-native engineering organization at Mizuho
·
(
Main stage
 // presented in Japanese
)
·
Kentaro Someya
Mizuho Financial Group, Inc.
Tatsuto Fujii
Mizuho Financial Group, Inc.
Running an AI-native engineering org
·
(
Breakout stage
)
·
Fiona Fung
Anthropic
15:20 – 15:50
The capability curve
·
(
Main stage
)
·
Theo Chu
Anthropic
Rebuilding SaaS for AI: Where the done-for-you experience finally began
·
(
Breakout stage
 // presented in Japanese
)
·
Ryu Yokoji
freee K.K.
15:30 – 16:15
Build AI agents using Claude in Microsoft Foundry
·
(
Workshop
 // presented in Japanese
)
·
Madoka Chiyoda
Microsoft
Nobu Tanahashi
Microsoft
16:05 – 16:35
How NRI picks models with business-task benchmarks: A continuous eval loop for enterprise adoption
·
(
Main stage
 // presented in Japanese
)
·
Yuki Kitamura
Nomura Research Institute, Ltd.
Building with Claude on Google Cloud
·
(
Breakout stage
 // presented in Japanese
)
·
Ivan Nardini
Google Cloud
Kaz Sato
Google Cloud
16:30 – 17:15
Build a proactive agent workflow with Claude Code
·
(
Workshop
)
·
Ash Prabaker
Anthropic
Christian Ryan
Anthropic
16:50 – 17:20
Getting more out of the Claude Platform
·
(
Main stage
)
·
Brad Abrams
Anthropic
Rod Howarth
Anthropic
Toward human-on-the-loop: How Mercari is transforming our software development into AI-native
·
(
Breakout stage
 // presented in Japanese
)
·
Yu Nakai
Mercari, Inc.
17:30 – 18:15
The prompting playbook
·
(
Workshop
)
·
Hannah Moran
Anthropic
17:35 – 18:05
The democratization of software development, and the future of the Japanese community
·
(
Main stage
 // presented in Japanese
)
·
Junichiro Tsuji
Anthropic
18:00 – 20:00
Evening reception

Keynotes, demos, and conversations with the teams behind Claude. Recorded at Code w/ Claude 2026 Tokyo and ready to replay.