Canva AI is a fully agentic, conversational platform serving tens of millions of users a month, leveraging Claude. Danny Wu, Head of AI Products, walks through the architecture behind it: the cost and reliability tradeoffs that come with operating at this scale, and what the team would do differently building it from scratch today.

Demos and office hours run all day. Drop by for a demo between sessions. Sign up in advance for office hours. All times in Japan Standard Time (JST).

A note on language. Sessions run primarily in English with some in Japanese (marked on the agenda), and live simultaneous interpretation is available in both directions throughout the event. Office hours are held in English.

08:00 – 09:00
Check-in and breakfast
09:00 – 10:00
Opening keynote
·
(Main stage)
·
Angela Jiang
Anthropic
Cat Wu
Anthropic
Dianne Penn
Anthropic
Katelyn Lesse
Anthropic
10:00 – 10:30
Morning break
10:30 – 11:00
What's new in Claude Code
·
(
Main stage
)
·
Charmaine Lee
Anthropic
Memory and dreaming for self-learning agents
·
(
Breakout stage
)
·
Mahesh Murag
Anthropic
10:30 – 11:15
Picking the right model
·
(
Workshop
)
·
Rodrigo Olivares
Anthropic
11:15 – 11:45
The expanding toolkit
·
(
Breakout stage
)
·
Jake Dejno
Anthropic
11:30 – 12:15
Beyond the basics with Claude Code
·
(
Workshop
)
·
Sosuke Suzuki
Anthropic
12:00 – 12:30
How to get to production faster with Claude Managed Agents
·
(
Main stage
)
·
Jess Yan
Anthropic
Michael Cohen
Anthropic
Yusuke Kaji
Rakuten Group, Inc.
From "AI-assisted" to "AI-delegated": Redesigning the development process to standardize AI across the org
·
(
Breakout stage
 // presented in Japanese
)
·
Kohei Noguchi
CyberAgent, Inc. / MG-DX Inc.
12:30 – 14:00
Lunch
12:30 – 13:15
Stop babysitting your agents
·
(
Workshop
)
·
Sid Bidasaria
Anthropic
13:30 – 14:15
AI with Claude on AWS: From code to orchestration
·
(
Workshop
 // presented in Japanese
)
·
Kazuya Iwami
AWS
13:50 – 14:20
Rakuten's AI-nization: Autonomy × empowerment
·
(
Main stage
 // presented in Japanese
)
·
Yusuke Kaji
Rakuten Group, Inc.
The thinking lever
·
(
Breakout stage
)
·
Donny Greenberg
Anthropic
14:30 – 15:15
14:35 – 15:05
Building an AI-native engineering organization at Mizuho
·
(
Main stage
 // presented in Japanese
)
·
Kentaro Someya
Mizuho Financial Group, Inc.
Tatsuto Fujii
Mizuho Financial Group, Inc.
Running an AI-native engineering org
·
(
Breakout stage
)
·
Fiona Fung
Anthropic
15:20 – 15:50
The capability curve
·
(
Main stage
)
·
Theo Chu
Anthropic
Rebuilding SaaS for AI: Where the done-for-you experience finally began
·
(
Breakout stage
 // presented in Japanese
)
·
Ryu Yokoji
freee K.K.
15:30 – 16:15
Build AI agents using Claude in Microsoft Foundry
·
(
Workshop
 // presented in Japanese
)
·
Madoka Chiyoda
Microsoft
Nobu Tanahashi
Microsoft
16:05 – 16:35
How NRI picks models with business-task benchmarks: A continuous eval loop for enterprise adoption
·
(
Main stage
 // presented in Japanese
)
·
Yuki Kitamura
Nomura Research Institute, Ltd.
Building with Claude on Google Cloud
·
(
Breakout stage
 // presented in Japanese
)
·
Ivan Nardini
Google Cloud
Kaz Sato
Google Cloud
16:30 – 17:15
Build a proactive agent workflow with Claude Code
·
(
Workshop
)
·
Ash Prabaker
Anthropic
Christian Ryan
Anthropic
16:50 – 17:20
Getting more out of the Claude Platform
·
(
Main stage
)
·
Brad Abrams
Anthropic
Rod Howarth
Anthropic
Toward human-on-the-loop: How Mercari is transforming our software development into AI-native
·
(
Breakout stage
 // presented in Japanese
)
·
Yu Nakai
Mercari, Inc.
17:30 – 18:15
The prompting playbook
·
(
Workshop
)
·
Hannah Moran
Anthropic
17:35 – 18:05
The democratization of software development, and the future of the Japanese community
·
(
Main stage
 // presented in Japanese
)
·
Junichiro Tsuji
Anthropic
18:00 – 20:00
Evening reception

Keynotes, demos, and conversations with the teams behind Claude. Recorded at Code w/ Claude 2026 Tokyo and ready to replay.

Inside Canva AI: Architecting an agentic system for tens of millions of users | Session | Code w/ Claude 2026