How memory and dreaming turn Claude Managed Agents into self-learning systems. This session walks through design considerations for memory architectures and how dreaming verifies and enriches memory between sessions.

Demos and office hours run all day. Drop by for a demo between sessions. Sign up in advance for office hours. All times in Japan Standard Time (JST).

A note on language. Sessions run primarily in English with some in Japanese (marked on the agenda), and live simultaneous interpretation is available in both directions throughout the event. Office hours are held in English.

08:00 – 09:00
Check-in and breakfast
09:00 – 10:00
Opening keynote
·
(Main stage)
·
Angela Jiang
Anthropic
Cat Wu
Anthropic
Dianne Penn
Anthropic
Katelyn Lesse
Anthropic
10:00 – 10:30
Morning break
10:30 – 11:00
What's new in Claude Code
·
(
Main stage
)
·
Charmaine Lee
Anthropic
Memory and dreaming for self-learning agents
·
(
Breakout stage
)
·
Mahesh Murag
Anthropic
10:30 – 11:15
Picking the right model
·
(
Workshop
)
·
Rodrigo Olivares
Anthropic
11:15 – 11:45
The expanding toolkit
·
(
Breakout stage
)
·
Jake Dejno
Anthropic
11:30 – 12:15
Beyond the basics with Claude Code
·
(
Workshop
)
·
Sosuke Suzuki
Anthropic
12:00 – 12:30
How to get to production faster with Claude Managed Agents
·
(
Main stage
)
·
Jess Yan
Anthropic
Michael Cohen
Anthropic
Yusuke Kaji
Rakuten Group, Inc.
From "AI-assisted" to "AI-delegated": Redesigning the development process to standardize AI across the org
·
(
Breakout stage
 // presented in Japanese
)
·
Kohei Noguchi
CyberAgent, Inc. / MG-DX Inc.
12:30 – 14:00
Lunch
12:30 – 13:15
Stop babysitting your agents
·
(
Workshop
)
·
Sid Bidasaria
Anthropic
13:30 – 14:15
AI with Claude on AWS: From code to orchestration
·
(
Workshop
 // presented in Japanese
)
·
Kazuya Iwami
AWS
13:50 – 14:20
Rakuten's AI-nization: Autonomy × empowerment
·
(
Main stage
 // presented in Japanese
)
·
Yusuke Kaji
Rakuten Group, Inc.
The thinking lever
·
(
Breakout stage
)
·
Donny Greenberg
Anthropic
14:30 – 15:15
14:35 – 15:05
Building an AI-native engineering organization at Mizuho
·
(
Main stage
 // presented in Japanese
)
·
Kentaro Someya
Mizuho Financial Group, Inc.
Tatsuto Fujii
Mizuho Financial Group, Inc.
Running an AI-native engineering org
·
(
Breakout stage
)
·
Fiona Fung
Anthropic
15:20 – 15:50
The capability curve
·
(
Main stage
)
·
Theo Chu
Anthropic
Rebuilding SaaS for AI: Where the done-for-you experience finally began
·
(
Breakout stage
 // presented in Japanese
)
·
Ryu Yokoji
freee K.K.
15:30 – 16:15
Build AI agents using Claude in Microsoft Foundry
·
(
Workshop
 // presented in Japanese
)
·
Madoka Chiyoda
Microsoft
Nobu Tanahashi
Microsoft
16:05 – 16:35
How NRI picks models with business-task benchmarks: A continuous eval loop for enterprise adoption
·
(
Main stage
 // presented in Japanese
)
·
Yuki Kitamura
Nomura Research Institute, Ltd.
Building with Claude on Google Cloud
·
(
Breakout stage
 // presented in Japanese
)
·
Ivan Nardini
Google Cloud
Kaz Sato
Google Cloud
16:30 – 17:15
Build a proactive agent workflow with Claude Code
·
(
Workshop
)
·
Ash Prabaker
Anthropic
Christian Ryan
Anthropic
16:50 – 17:20
Getting more out of the Claude Platform
·
(
Main stage
)
·
Brad Abrams
Anthropic
Rod Howarth
Anthropic
Toward human-on-the-loop: How Mercari is transforming our software development into AI-native
·
(
Breakout stage
 // presented in Japanese
)
·
Yu Nakai
Mercari, Inc.
17:30 – 18:15
The prompting playbook
·
(
Workshop
)
·
Hannah Moran
Anthropic
17:35 – 18:05
The democratization of software development, and the future of the Japanese community
·
(
Main stage
 // presented in Japanese
)
·
Junichiro Tsuji
Anthropic
18:00 – 20:00
Evening reception

Keynotes, demos, and conversations with the teams behind Claude. Recorded at Code w/ Claude 2026 Tokyo and ready to replay.