At Mercari, 100% of employees use AI and 70% of production code is AI-involved — but expertise had become trapped in individual chat logs. Yu Nakai shares how Mercari built Agent-Spec Driven Development (ASDD) and an Agent Harness to shift from Human-in-the-Loop to Human-on-the-Loop, lifting PR throughput ~1.6x for high-AI-usage engineers and turning individual-bound agents into team-shared ones across the SDLC.

Demos and office hours run all day. Drop by for a demo between sessions. Sign up in advance for office hours. All times in Japan Standard Time (JST).

A note on language. Sessions run primarily in English with some in Japanese (marked on the agenda), and live simultaneous interpretation is available in both directions throughout the event. Office hours are held in English.

08:00 – 09:00
Check-in and breakfast
09:00 – 10:00
Opening keynote
·
(Main stage)
·
Angela Jiang
Anthropic
Cat Wu
Anthropic
Dianne Penn
Anthropic
Katelyn Lesse
Anthropic
10:00 – 10:30
Morning break
10:30 – 11:00
What's new in Claude Code
·
(
Main stage
)
·
Charmaine Lee
Anthropic
Memory and dreaming for self-learning agents
·
(
Breakout stage
)
·
Mahesh Murag
Anthropic
10:30 – 11:15
Picking the right model
·
(
Workshop
)
·
Rodrigo Olivares
Anthropic
11:15 – 11:45
The expanding toolkit
·
(
Breakout stage
)
·
Jake Dejno
Anthropic
11:30 – 12:15
Beyond the basics with Claude Code
·
(
Workshop
)
·
Sosuke Suzuki
Anthropic
12:00 – 12:30
How to get to production faster with Claude Managed Agents
·
(
Main stage
)
·
Jess Yan
Anthropic
Michael Cohen
Anthropic
Yusuke Kaji
Rakuten Group, Inc.
From "AI-assisted" to "AI-delegated": Redesigning the development process to standardize AI across the org
·
(
Breakout stage
 // presented in Japanese
)
·
Kohei Noguchi
CyberAgent, Inc. / MG-DX Inc.
12:30 – 14:00
Lunch
12:30 – 13:15
Stop babysitting your agents
·
(
Workshop
)
·
Sid Bidasaria
Anthropic
13:30 – 14:15
AI with Claude on AWS: From code to orchestration
·
(
Workshop
 // presented in Japanese
)
·
Kazuya Iwami
AWS
13:50 – 14:20
Rakuten's AI-nization: Autonomy × empowerment
·
(
Main stage
 // presented in Japanese
)
·
Yusuke Kaji
Rakuten Group, Inc.
The thinking lever
·
(
Breakout stage
)
·
Donny Greenberg
Anthropic
14:30 – 15:15
14:35 – 15:05
Building an AI-native engineering organization at Mizuho
·
(
Main stage
 // presented in Japanese
)
·
Kentaro Someya
Mizuho Financial Group, Inc.
Tatsuto Fujii
Mizuho Financial Group, Inc.
Running an AI-native engineering org
·
(
Breakout stage
)
·
Fiona Fung
Anthropic
15:20 – 15:50
The capability curve
·
(
Main stage
)
·
Theo Chu
Anthropic
Rebuilding SaaS for AI: Where the done-for-you experience finally began
·
(
Breakout stage
 // presented in Japanese
)
·
Ryu Yokoji
freee K.K.
15:30 – 16:15
Build AI agents using Claude in Microsoft Foundry
·
(
Workshop
 // presented in Japanese
)
·
Madoka Chiyoda
Microsoft
Nobu Tanahashi
Microsoft
16:05 – 16:35
How NRI picks models with business-task benchmarks: A continuous eval loop for enterprise adoption
·
(
Main stage
 // presented in Japanese
)
·
Yuki Kitamura
Nomura Research Institute, Ltd.
Building with Claude on Google Cloud
·
(
Breakout stage
 // presented in Japanese
)
·
Ivan Nardini
Google Cloud
Kaz Sato
Google Cloud
16:30 – 17:15
Build a proactive agent workflow with Claude Code
·
(
Workshop
)
·
Ash Prabaker
Anthropic
Christian Ryan
Anthropic
16:50 – 17:20
Getting more out of the Claude Platform
·
(
Main stage
)
·
Brad Abrams
Anthropic
Rod Howarth
Anthropic
Toward human-on-the-loop: How Mercari is transforming our software development into AI-native
·
(
Breakout stage
 // presented in Japanese
)
·
Yu Nakai
Mercari, Inc.
17:30 – 18:15
The prompting playbook
·
(
Workshop
)
·
Hannah Moran
Anthropic
17:35 – 18:05
The democratization of software development, and the future of the Japanese community
·
(
Main stage
 // presented in Japanese
)
·
Junichiro Tsuji
Anthropic
18:00 – 20:00
Evening reception

Keynotes, demos, and conversations with the teams behind Claude. Recorded at Code w/ Claude 2026 Tokyo and ready to replay.

Toward human-on-the-loop: How Mercari is transforming our software development into AI-native | Session | Code w/ Claude 2026