Mizuho Financial Group is redesigning banking operations on the premise of AI, not just using generative AI for efficiency. Tatsuto Fujii and Kentaro Someya walk through the AI Oriented Architecture (AIOA) and agent platform they built to meet financial-grade governance and auditability, with real examples of moving beyond PoCs using Claude Code, Skills, MCP, and a custom harness — from both management and development-floor perspectives.

Demos and office hours run all day. Drop by for a demo between sessions. Sign up in advance for office hours. All times in Japan Standard Time (JST).

A note on language. Sessions run primarily in English with some in Japanese (marked on the agenda), and live simultaneous interpretation is available in both directions throughout the event. Office hours are held in English.

08:00 – 09:00
Check-in and breakfast
09:00 – 10:00
Opening keynote
·
(Main stage)
·
Angela Jiang
Anthropic
Cat Wu
Anthropic
Dianne Penn
Anthropic
Katelyn Lesse
Anthropic
10:00 – 10:30
Morning break
10:30 – 11:00
What's new in Claude Code
·
(
Main stage
)
·
Charmaine Lee
Anthropic
Memory and dreaming for self-learning agents
·
(
Breakout stage
)
·
Mahesh Murag
Anthropic
10:30 – 11:15
Picking the right model
·
(
Workshop
)
·
Rodrigo Olivares
Anthropic
11:15 – 11:45
The expanding toolkit
·
(
Breakout stage
)
·
Jake Dejno
Anthropic
11:30 – 12:15
Beyond the basics with Claude Code
·
(
Workshop
)
·
Sosuke Suzuki
Anthropic
12:00 – 12:30
How to get to production faster with Claude Managed Agents
·
(
Main stage
)
·
Jess Yan
Anthropic
Michael Cohen
Anthropic
Yusuke Kaji
Rakuten Group, Inc.
From "AI-assisted" to "AI-delegated": Redesigning the development process to standardize AI across the org
·
(
Breakout stage
 // presented in Japanese
)
·
Kohei Noguchi
CyberAgent, Inc. / MG-DX Inc.
12:30 – 14:00
Lunch
12:30 – 13:15
Stop babysitting your agents
·
(
Workshop
)
·
Sid Bidasaria
Anthropic
13:30 – 14:15
AI with Claude on AWS: From code to orchestration
·
(
Workshop
 // presented in Japanese
)
·
Kazuya Iwami
AWS
13:50 – 14:20
Rakuten's AI-nization: Autonomy × empowerment
·
(
Main stage
 // presented in Japanese
)
·
Yusuke Kaji
Rakuten Group, Inc.
The thinking lever
·
(
Breakout stage
)
·
Donny Greenberg
Anthropic
14:30 – 15:15
14:35 – 15:05
Building an AI-native engineering organization at Mizuho
·
(
Main stage
 // presented in Japanese
)
·
Kentaro Someya
Mizuho Financial Group, Inc.
Tatsuto Fujii
Mizuho Financial Group, Inc.
Running an AI-native engineering org
·
(
Breakout stage
)
·
Fiona Fung
Anthropic
15:20 – 15:50
The capability curve
·
(
Main stage
)
·
Theo Chu
Anthropic
Rebuilding SaaS for AI: Where the done-for-you experience finally began
·
(
Breakout stage
 // presented in Japanese
)
·
Ryu Yokoji
freee K.K.
15:30 – 16:15
Build AI agents using Claude in Microsoft Foundry
·
(
Workshop
 // presented in Japanese
)
·
Madoka Chiyoda
Microsoft
Nobu Tanahashi
Microsoft
16:05 – 16:35
How NRI picks models with business-task benchmarks: A continuous eval loop for enterprise adoption
·
(
Main stage
 // presented in Japanese
)
·
Yuki Kitamura
Nomura Research Institute, Ltd.
Building with Claude on Google Cloud
·
(
Breakout stage
 // presented in Japanese
)
·
Ivan Nardini
Google Cloud
Kaz Sato
Google Cloud
16:30 – 17:15
Build a proactive agent workflow with Claude Code
·
(
Workshop
)
·
Ash Prabaker
Anthropic
Christian Ryan
Anthropic
16:50 – 17:20
Getting more out of the Claude Platform
·
(
Main stage
)
·
Brad Abrams
Anthropic
Rod Howarth
Anthropic
Toward human-on-the-loop: How Mercari is transforming our software development into AI-native
·
(
Breakout stage
 // presented in Japanese
)
·
Yu Nakai
Mercari, Inc.
17:30 – 18:15
The prompting playbook
·
(
Workshop
)
·
Hannah Moran
Anthropic
17:35 – 18:05
The democratization of software development, and the future of the Japanese community
·
(
Main stage
 // presented in Japanese
)
·
Junichiro Tsuji
Anthropic
18:00 – 20:00
Evening reception

Keynotes, demos, and conversations with the teams behind Claude. Recorded at Code w/ Claude 2026 Tokyo and ready to replay.