NRI runs continuous, business-perspective model evaluations across industries and business types, beyond standard LLM benchmarks to give clients the right model for each release. Yuki Kitamura, General Manager, shares NRI's evaluation-first approach — having assessed Claude's enterprise suitability from the earliest stages and become one of Japan's first certified Amazon Bedrock resellers — including frameworks for evaluation-driven design in the agentic era.

Demos and office hours run all day. Drop by for a demo between sessions. Sign up in advance for office hours. All times in Japan Standard Time (JST).

A note on language. Sessions run primarily in English with some in Japanese (marked on the agenda), and live simultaneous interpretation is available in both directions throughout the event. Office hours are held in English.

08:00 – 09:00
Check-in and breakfast
09:00 – 10:00
Opening keynote
·
(Main stage)
·
Angela Jiang
Anthropic
Cat Wu
Anthropic
Dianne Penn
Anthropic
Katelyn Lesse
Anthropic
10:00 – 10:30
Morning break
10:30 – 11:00
What's new in Claude Code
·
(
Main stage
)
·
Charmaine Lee
Anthropic
Memory and dreaming for self-learning agents
·
(
Breakout stage
)
·
Mahesh Murag
Anthropic
10:30 – 11:15
Picking the right model
·
(
Workshop
)
·
Rodrigo Olivares
Anthropic
11:15 – 11:45
The expanding toolkit
·
(
Breakout stage
)
·
Jake Dejno
Anthropic
11:30 – 12:15
Beyond the basics with Claude Code
·
(
Workshop
)
·
Sosuke Suzuki
Anthropic
12:00 – 12:30
How to get to production faster with Claude Managed Agents
·
(
Main stage
)
·
Jess Yan
Anthropic
Michael Cohen
Anthropic
Yusuke Kaji
Rakuten Group, Inc.
From "AI-assisted" to "AI-delegated": Redesigning the development process to standardize AI across the org
·
(
Breakout stage
 // presented in Japanese
)
·
Kohei Noguchi
CyberAgent, Inc. / MG-DX Inc.
12:30 – 14:00
Lunch
12:30 – 13:15
Stop babysitting your agents
·
(
Workshop
)
·
Sid Bidasaria
Anthropic
13:30 – 14:15
AI with Claude on AWS: From code to orchestration
·
(
Workshop
 // presented in Japanese
)
·
Kazuya Iwami
AWS
13:50 – 14:20
Rakuten's AI-nization: Autonomy × empowerment
·
(
Main stage
 // presented in Japanese
)
·
Yusuke Kaji
Rakuten Group, Inc.
The thinking lever
·
(
Breakout stage
)
·
Donny Greenberg
Anthropic
14:30 – 15:15
14:35 – 15:05
Building an AI-native engineering organization at Mizuho
·
(
Main stage
 // presented in Japanese
)
·
Kentaro Someya
Mizuho Financial Group, Inc.
Tatsuto Fujii
Mizuho Financial Group, Inc.
Running an AI-native engineering org
·
(
Breakout stage
)
·
Fiona Fung
Anthropic
15:20 – 15:50
The capability curve
·
(
Main stage
)
·
Theo Chu
Anthropic
Rebuilding SaaS for AI: Where the done-for-you experience finally began
·
(
Breakout stage
 // presented in Japanese
)
·
Ryu Yokoji
freee K.K.
15:30 – 16:15
Build AI agents using Claude in Microsoft Foundry
·
(
Workshop
 // presented in Japanese
)
·
Madoka Chiyoda
Microsoft
Nobu Tanahashi
Microsoft
16:05 – 16:35
How NRI picks models with business-task benchmarks: A continuous eval loop for enterprise adoption
·
(
Main stage
 // presented in Japanese
)
·
Yuki Kitamura
Nomura Research Institute, Ltd.
Building with Claude on Google Cloud
·
(
Breakout stage
 // presented in Japanese
)
·
Ivan Nardini
Google Cloud
Kaz Sato
Google Cloud
16:30 – 17:15
Build a proactive agent workflow with Claude Code
·
(
Workshop
)
·
Ash Prabaker
Anthropic
Christian Ryan
Anthropic
16:50 – 17:20
Getting more out of the Claude Platform
·
(
Main stage
)
·
Brad Abrams
Anthropic
Rod Howarth
Anthropic
Toward human-on-the-loop: How Mercari is transforming our software development into AI-native
·
(
Breakout stage
 // presented in Japanese
)
·
Yu Nakai
Mercari, Inc.
17:30 – 18:15
The prompting playbook
·
(
Workshop
)
·
Hannah Moran
Anthropic
17:35 – 18:05
The democratization of software development, and the future of the Japanese community
·
(
Main stage
 // presented in Japanese
)
·
Junichiro Tsuji
Anthropic
18:00 – 20:00
Evening reception

Keynotes, demos, and conversations with the teams behind Claude. Recorded at Code w/ Claude 2026 Tokyo and ready to replay.

How NRI picks models with business-task benchmarks: A continuous eval loop for enterprise adoption | Session | Code w/ Claude 2026