Demos and office hours run all day. Drop by for a demo between sessions. Sign up in advance for office hours. All times in Japan Standard Time (JST).

A note on language. Sessions run primarily in English with some in Japanese (marked on the agenda), and live simultaneous interpretation is available in both directions throughout the event. Office hours are held in English.

08:00 – 09:00
Check-in and breakfast
09:00 – 10:00
Opening keynote
·
(Main stage)
·
Angela Jiang
Anthropic
Cat Wu
Anthropic
Dianne Penn
Anthropic
Katelyn Lesse
Anthropic
10:00 – 10:30
Morning break
10:30 – 11:00
What's new in Claude Code
·
(
Main stage
)
·
Charmaine Lee
Anthropic
Memory and dreaming for self-learning agents
·
(
Breakout stage
)
·
Mahesh Murag
Anthropic
10:30 – 11:15
Picking the right model
·
(
Workshop
)
·
Rodrigo Olivares
Anthropic
11:15 – 11:45
The expanding toolkit
·
(
Breakout stage
)
·
Jake Dejno
Anthropic
11:30 – 12:15
Beyond the basics with Claude Code
·
(
Workshop
)
·
Sosuke Suzuki
Anthropic
12:00 – 12:30
How to get to production faster with Claude Managed Agents
·
(
Main stage
)
·
Jess Yan
Anthropic
Michael Cohen
Anthropic
Yusuke Kaji
Rakuten Group, Inc.
From "AI-assisted" to "AI-delegated": Redesigning the development process to standardize AI across the org
·
(
Breakout stage
 // presented in Japanese
)
·
Kohei Noguchi
CyberAgent, Inc. / MG-DX Inc.
12:30 – 14:00
Lunch
12:30 – 13:15
Stop babysitting your agents
·
(
Workshop
)
·
Sid Bidasaria
Anthropic
13:30 – 14:15
AI with Claude on AWS: From code to orchestration
·
(
Workshop
 // presented in Japanese
)
·
Kazuya Iwami
AWS
13:50 – 14:20
Rakuten's AI-nization: Autonomy × empowerment
·
(
Main stage
 // presented in Japanese
)
·
Yusuke Kaji
Rakuten Group, Inc.
The thinking lever
·
(
Breakout stage
)
·
Donny Greenberg
Anthropic
14:30 – 15:15
14:35 – 15:05
Building an AI-native engineering organization at Mizuho
·
(
Main stage
 // presented in Japanese
)
·
Kentaro Someya
Mizuho Financial Group, Inc.
Tatsuto Fujii
Mizuho Financial Group, Inc.
Running an AI-native engineering org
·
(
Breakout stage
)
·
Fiona Fung
Anthropic
15:20 – 15:50
The capability curve
·
(
Main stage
)
·
Theo Chu
Anthropic
Rebuilding SaaS for AI: Where the done-for-you experience finally began
·
(
Breakout stage
 // presented in Japanese
)
·
Ryu Yokoji
freee K.K.
15:30 – 16:15
Build AI agents using Claude in Microsoft Foundry
·
(
Workshop
 // presented in Japanese
)
·
Madoka Chiyoda
Microsoft
Nobu Tanahashi
Microsoft
16:05 – 16:35
How NRI picks models with business-task benchmarks: A continuous eval loop for enterprise adoption
·
(
Main stage
 // presented in Japanese
)
·
Yuki Kitamura
Nomura Research Institute, Ltd.
Building with Claude on Google Cloud
·
(
Breakout stage
 // presented in Japanese
)
·
Ivan Nardini
Google Cloud
Kaz Sato
Google Cloud
16:30 – 17:15
Build a proactive agent workflow with Claude Code
·
(
Workshop
)
·
Ash Prabaker
Anthropic
Christian Ryan
Anthropic
16:50 – 17:20
Getting more out of the Claude Platform
·
(
Main stage
)
·
Brad Abrams
Anthropic
Rod Howarth
Anthropic
Toward human-on-the-loop: How Mercari is transforming our software development into AI-native
·
(
Breakout stage
 // presented in Japanese
)
·
Yu Nakai
Mercari, Inc.
17:30 – 18:15
The prompting playbook
·
(
Workshop
)
·
Hannah Moran
Anthropic
17:35 – 18:05
The democratization of software development, and the future of the Japanese community
·
(
Main stage
 // presented in Japanese
)
·
Junichiro Tsuji
Anthropic
18:00 – 20:00
Evening reception

Keynotes, demos, and conversations with the teams behind Claude. Recorded at Code w/ Claude 2026 Tokyo and ready to replay.