Hands-on techniques for testing and comparing models against your use case, so you can make a confident call each time a new release ships.

Demos and office hours run all day. Drop by for a demo between sessions. Sign up in advance for office hours. All times in Japan Standard Time (JST).

A note on language. Sessions run primarily in English with some in Japanese (marked on the agenda), and live simultaneous interpretation is available in both directions throughout the event. Office hours are held in English.

08:00 – 09:00
Check-in and breakfast
09:00 – 10:00
Opening keynote
·
(Main stage)
·
Angela Jiang
Anthropic
Cat Wu
Anthropic
Dianne Penn
Anthropic
Katelyn Lesse
Anthropic
10:00 – 10:30
Morning break
10:30 – 11:00
What's new in Claude Code
·
(
Main stage
)
·
Charmaine Lee
Anthropic
Memory and dreaming for self-learning agents
·
(
Breakout stage
)
·
Mahesh Murag
Anthropic
10:30 – 11:15
Picking the right model
·
(
Workshop
)
·
Rodrigo Olivares
Anthropic
11:15 – 11:45
The expanding toolkit
·
(
Breakout stage
)
·
Jake Dejno
Anthropic
11:30 – 12:15
Beyond the basics with Claude Code
·
(
Workshop
)
·
Sosuke Suzuki
Anthropic
12:00 – 12:30
How to get to production faster with Claude Managed Agents
·
(
Main stage
)
·
Jess Yan
Anthropic
Michael Cohen
Anthropic
Yusuke Kaji
Rakuten Group, Inc.
From "AI-assisted" to "AI-delegated": Redesigning the development process to standardize AI across the org
·
(
Breakout stage
 // presented in Japanese
)
·
Kohei Noguchi
CyberAgent, Inc. / MG-DX Inc.
12:30 – 14:00
Lunch
12:30 – 13:15
Stop babysitting your agents
·
(
Workshop
)
·
Sid Bidasaria
Anthropic
13:30 – 14:15
AI with Claude on AWS: From code to orchestration
·
(
Workshop
 // presented in Japanese
)
·
Kazuya Iwami
AWS
13:50 – 14:20
Rakuten's AI-nization: Autonomy × empowerment
·
(
Main stage
 // presented in Japanese
)
·
Yusuke Kaji
Rakuten Group, Inc.
The thinking lever
·
(
Breakout stage
)
·
Donny Greenberg
Anthropic
14:30 – 15:15
14:35 – 15:05
Building an AI-native engineering organization at Mizuho
·
(
Main stage
 // presented in Japanese
)
·
Kentaro Someya
Mizuho Financial Group, Inc.
Tatsuto Fujii
Mizuho Financial Group, Inc.
Running an AI-native engineering org
·
(
Breakout stage
)
·
Fiona Fung
Anthropic
15:20 – 15:50
The capability curve
·
(
Main stage
)
·
Theo Chu
Anthropic
Rebuilding SaaS for AI: Where the done-for-you experience finally began
·
(
Breakout stage
 // presented in Japanese
)
·
Ryu Yokoji
freee K.K.
15:30 – 16:15
Build AI agents using Claude in Microsoft Foundry
·
(
Workshop
 // presented in Japanese
)
·
Madoka Chiyoda
Microsoft
Nobu Tanahashi
Microsoft
16:05 – 16:35
How NRI picks models with business-task benchmarks: A continuous eval loop for enterprise adoption
·
(
Main stage
 // presented in Japanese
)
·
Yuki Kitamura
Nomura Research Institute, Ltd.
Building with Claude on Google Cloud
·
(
Breakout stage
 // presented in Japanese
)
·
Ivan Nardini
Google Cloud
Kaz Sato
Google Cloud
16:30 – 17:15
Build a proactive agent workflow with Claude Code
·
(
Workshop
)
·
Ash Prabaker
Anthropic
Christian Ryan
Anthropic
16:50 – 17:20
Getting more out of the Claude Platform
·
(
Main stage
)
·
Brad Abrams
Anthropic
Rod Howarth
Anthropic
Toward human-on-the-loop: How Mercari is transforming our software development into AI-native
·
(
Breakout stage
 // presented in Japanese
)
·
Yu Nakai
Mercari, Inc.
17:30 – 18:15
The prompting playbook
·
(
Workshop
)
·
Hannah Moran
Anthropic
17:35 – 18:05
The democratization of software development, and the future of the Japanese community
·
(
Main stage
 // presented in Japanese
)
·
Junichiro Tsuji
Anthropic
18:00 – 20:00
Evening reception

Keynotes, demos, and conversations with the teams behind Claude. Recorded at Code w/ Claude 2026 Tokyo and ready to replay.