Routines turn Claude Code into a proactive teammate that reads your repo and opens a PR before you've opened your laptop. You'll see one built end to end, learn the trigger, context, and steering decisions behind any routine, and leave one /schedule command away from your first.

Demos and office hours run all day. Drop by for a demo between sessions. Sign up in advance for office hours. All times in Japan Standard Time (JST).

A note on language. Sessions run primarily in English with some in Japanese (marked on the agenda), and live simultaneous interpretation is available in both directions throughout the event. Office hours are held in English.

08:00 – 09:00
Check-in and breakfast
09:00 – 10:00
Opening keynote
·
(Main stage)
·
Angela Jiang
Anthropic
Cat Wu
Anthropic
Dianne Penn
Anthropic
Katelyn Lesse
Anthropic
10:00 – 10:30
Morning break
10:30 – 11:00
What's new in Claude Code
·
(
Main stage
)
·
Charmaine Lee
Anthropic
Memory and dreaming for self-learning agents
·
(
Breakout stage
)
·
Mahesh Murag
Anthropic
10:30 – 11:15
Picking the right model
·
(
Workshop
)
·
Rodrigo Olivares
Anthropic
11:15 – 11:45
The expanding toolkit
·
(
Breakout stage
)
·
Jake Dejno
Anthropic
11:30 – 12:15
Beyond the basics with Claude Code
·
(
Workshop
)
·
Sosuke Suzuki
Anthropic
12:00 – 12:30
How to get to production faster with Claude Managed Agents
·
(
Main stage
)
·
Jess Yan
Anthropic
Michael Cohen
Anthropic
Yusuke Kaji
Rakuten Group, Inc.
From "AI-assisted" to "AI-delegated": Redesigning the development process to standardize AI across the org
·
(
Breakout stage
 // presented in Japanese
)
·
Kohei Noguchi
CyberAgent, Inc. / MG-DX Inc.
12:30 – 14:00
Lunch
12:30 – 13:15
Stop babysitting your agents
·
(
Workshop
)
·
Sid Bidasaria
Anthropic
13:30 – 14:15
AI with Claude on AWS: From code to orchestration
·
(
Workshop
 // presented in Japanese
)
·
Kazuya Iwami
AWS
13:50 – 14:20
Rakuten's AI-nization: Autonomy × empowerment
·
(
Main stage
 // presented in Japanese
)
·
Yusuke Kaji
Rakuten Group, Inc.
The thinking lever
·
(
Breakout stage
)
·
Donny Greenberg
Anthropic
14:30 – 15:15
14:35 – 15:05
Building an AI-native engineering organization at Mizuho
·
(
Main stage
 // presented in Japanese
)
·
Kentaro Someya
Mizuho Financial Group, Inc.
Tatsuto Fujii
Mizuho Financial Group, Inc.
Running an AI-native engineering org
·
(
Breakout stage
)
·
Fiona Fung
Anthropic
15:20 – 15:50
The capability curve
·
(
Main stage
)
·
Theo Chu
Anthropic
Rebuilding SaaS for AI: Where the done-for-you experience finally began
·
(
Breakout stage
 // presented in Japanese
)
·
Ryu Yokoji
freee K.K.
15:30 – 16:15
Build AI agents using Claude in Microsoft Foundry
·
(
Workshop
 // presented in Japanese
)
·
Madoka Chiyoda
Microsoft
Nobu Tanahashi
Microsoft
16:05 – 16:35
How NRI picks models with business-task benchmarks: A continuous eval loop for enterprise adoption
·
(
Main stage
 // presented in Japanese
)
·
Yuki Kitamura
Nomura Research Institute, Ltd.
Building with Claude on Google Cloud
·
(
Breakout stage
 // presented in Japanese
)
·
Ivan Nardini
Google Cloud
Kaz Sato
Google Cloud
16:30 – 17:15
Build a proactive agent workflow with Claude Code
·
(
Workshop
)
·
Ash Prabaker
Anthropic
Christian Ryan
Anthropic
16:50 – 17:20
Getting more out of the Claude Platform
·
(
Main stage
)
·
Brad Abrams
Anthropic
Rod Howarth
Anthropic
Toward human-on-the-loop: How Mercari is transforming our software development into AI-native
·
(
Breakout stage
 // presented in Japanese
)
·
Yu Nakai
Mercari, Inc.
17:30 – 18:15
The prompting playbook
·
(
Workshop
)
·
Hannah Moran
Anthropic
17:35 – 18:05
The democratization of software development, and the future of the Japanese community
·
(
Main stage
 // presented in Japanese
)
·
Junichiro Tsuji
Anthropic
18:00 – 20:00
Evening reception

Keynotes, demos, and conversations with the teams behind Claude. Recorded at Code w/ Claude 2026 Tokyo and ready to replay.