At Rakuten, we evaluate the value of AI agent along two dimensions: how autonomously an agent can run, and how broadly it can empower people across our business. This session shares the wins and challenges we've encountered driving AI-nization across the company — how we evaluate models to maximize business value, why the ceiling is set by how work is structured rather than by model intelligence, and how we turn AI memory into a corporate asset. With real examples from production.

Demos and office hours run all day. Drop by for a demo between sessions. Sign up in advance for office hours. All times in Japan Standard Time (JST).

A note on language. Sessions run primarily in English with some in Japanese (marked on the agenda), and live simultaneous interpretation is available in both directions throughout the event. Office hours are held in English.

08:00 – 09:00
Check-in and breakfast
09:00 – 10:00
Opening keynote
·
(Main stage)
·
Angela Jiang
Anthropic
Cat Wu
Anthropic
Dianne Penn
Anthropic
Katelyn Lesse
Anthropic
10:00 – 10:30
Morning break
10:30 – 11:00
What's new in Claude Code
·
(
Main stage
)
·
Charmaine Lee
Anthropic
Memory and dreaming for self-learning agents
·
(
Breakout stage
)
·
Mahesh Murag
Anthropic
10:30 – 11:15
Picking the right model
·
(
Workshop
)
·
Rodrigo Olivares
Anthropic
11:15 – 11:45
The expanding toolkit
·
(
Breakout stage
)
·
Jake Dejno
Anthropic
11:30 – 12:15
Beyond the basics with Claude Code
·
(
Workshop
)
·
Sosuke Suzuki
Anthropic
12:00 – 12:30
How to get to production faster with Claude Managed Agents
·
(
Main stage
)
·
Jess Yan
Anthropic
Michael Cohen
Anthropic
Yusuke Kaji
Rakuten Group, Inc.
From "AI-assisted" to "AI-delegated": Redesigning the development process to standardize AI across the org
·
(
Breakout stage
 // presented in Japanese
)
·
Kohei Noguchi
CyberAgent, Inc. / MG-DX Inc.
12:30 – 14:00
Lunch
12:30 – 13:15
Stop babysitting your agents
·
(
Workshop
)
·
Sid Bidasaria
Anthropic
13:30 – 14:15
AI with Claude on AWS: From code to orchestration
·
(
Workshop
 // presented in Japanese
)
·
Kazuya Iwami
AWS
13:50 – 14:20
Rakuten's AI-nization: Autonomy × empowerment
·
(
Main stage
 // presented in Japanese
)
·
Yusuke Kaji
Rakuten Group, Inc.
The thinking lever
·
(
Breakout stage
)
·
Donny Greenberg
Anthropic
14:30 – 15:15
14:35 – 15:05
Building an AI-native engineering organization at Mizuho
·
(
Main stage
 // presented in Japanese
)
·
Kentaro Someya
Mizuho Financial Group, Inc.
Tatsuto Fujii
Mizuho Financial Group, Inc.
Running an AI-native engineering org
·
(
Breakout stage
)
·
Fiona Fung
Anthropic
15:20 – 15:50
The capability curve
·
(
Main stage
)
·
Theo Chu
Anthropic
Rebuilding SaaS for AI: Where the done-for-you experience finally began
·
(
Breakout stage
 // presented in Japanese
)
·
Ryu Yokoji
freee K.K.
15:30 – 16:15
Build AI agents using Claude in Microsoft Foundry
·
(
Workshop
 // presented in Japanese
)
·
Madoka Chiyoda
Microsoft
Nobu Tanahashi
Microsoft
16:05 – 16:35
How NRI picks models with business-task benchmarks: A continuous eval loop for enterprise adoption
·
(
Main stage
 // presented in Japanese
)
·
Yuki Kitamura
Nomura Research Institute, Ltd.
Building with Claude on Google Cloud
·
(
Breakout stage
 // presented in Japanese
)
·
Ivan Nardini
Google Cloud
Kaz Sato
Google Cloud
16:30 – 17:15
Build a proactive agent workflow with Claude Code
·
(
Workshop
)
·
Ash Prabaker
Anthropic
Christian Ryan
Anthropic
16:50 – 17:20
Getting more out of the Claude Platform
·
(
Main stage
)
·
Brad Abrams
Anthropic
Rod Howarth
Anthropic
Toward human-on-the-loop: How Mercari is transforming our software development into AI-native
·
(
Breakout stage
 // presented in Japanese
)
·
Yu Nakai
Mercari, Inc.
17:30 – 18:15
The prompting playbook
·
(
Workshop
)
·
Hannah Moran
Anthropic
17:35 – 18:05
The democratization of software development, and the future of the Japanese community
·
(
Main stage
 // presented in Japanese
)
·
Junichiro Tsuji
Anthropic
18:00 – 20:00
Evening reception

Keynotes, demos, and conversations with the teams behind Claude. Recorded at Code w/ Claude 2026 Tokyo and ready to replay.