When agentic coding goes from individual tool to org-wide default, the tool isn't the hard part…your processes are. Fiona Fung, Leader for Engineering and Product for Claude Code and Cowork, walks through how the bottlenecks changed at Anthropic (review, ownership, hiring) and the norms we rewrote to keep shipping.

Demos and office hours run all day. Drop by for a demo between sessions. Sign up in advance for office hours. All times in Japan Standard Time (JST).

A note on language. Sessions run primarily in English with some in Japanese (marked on the agenda), and live simultaneous interpretation is available in both directions throughout the event. Office hours are held in English.

08:00 – 09:00
Check-in and breakfast
09:00 – 10:00
Opening keynote
·
(Main stage)
·
Angela Jiang
Anthropic
Cat Wu
Anthropic
Dianne Penn
Anthropic
Katelyn Lesse
Anthropic
10:00 – 10:30
Morning break
10:30 – 11:00
What's new in Claude Code
·
(
Main stage
)
·
Charmaine Lee
Anthropic
Memory and dreaming for self-learning agents
·
(
Breakout stage
)
·
Mahesh Murag
Anthropic
10:30 – 11:15
Picking the right model
·
(
Workshop
)
·
Rodrigo Olivares
Anthropic
11:15 – 11:45
The expanding toolkit
·
(
Breakout stage
)
·
Jake Dejno
Anthropic
11:30 – 12:15
Beyond the basics with Claude Code
·
(
Workshop
)
·
Sosuke Suzuki
Anthropic
12:00 – 12:30
How to get to production faster with Claude Managed Agents
·
(
Main stage
)
·
Jess Yan
Anthropic
Michael Cohen
Anthropic
Yusuke Kaji
Rakuten Group, Inc.
From "AI-assisted" to "AI-delegated": Redesigning the development process to standardize AI across the org
·
(
Breakout stage
 // presented in Japanese
)
·
Kohei Noguchi
CyberAgent, Inc. / MG-DX Inc.
12:30 – 14:00
Lunch
12:30 – 13:15
Stop babysitting your agents
·
(
Workshop
)
·
Sid Bidasaria
Anthropic
13:30 – 14:15
AI with Claude on AWS: From code to orchestration
·
(
Workshop
 // presented in Japanese
)
·
Kazuya Iwami
AWS
13:50 – 14:20
Rakuten's AI-nization: Autonomy × empowerment
·
(
Main stage
 // presented in Japanese
)
·
Yusuke Kaji
Rakuten Group, Inc.
The thinking lever
·
(
Breakout stage
)
·
Donny Greenberg
Anthropic
14:30 – 15:15
14:35 – 15:05
Building an AI-native engineering organization at Mizuho
·
(
Main stage
 // presented in Japanese
)
·
Kentaro Someya
Mizuho Financial Group, Inc.
Tatsuto Fujii
Mizuho Financial Group, Inc.
Running an AI-native engineering org
·
(
Breakout stage
)
·
Fiona Fung
Anthropic
15:20 – 15:50
The capability curve
·
(
Main stage
)
·
Theo Chu
Anthropic
Rebuilding SaaS for AI: Where the done-for-you experience finally began
·
(
Breakout stage
 // presented in Japanese
)
·
Ryu Yokoji
freee K.K.
15:30 – 16:15
Build AI agents using Claude in Microsoft Foundry
·
(
Workshop
 // presented in Japanese
)
·
Madoka Chiyoda
Microsoft
Nobu Tanahashi
Microsoft
16:05 – 16:35
How NRI picks models with business-task benchmarks: A continuous eval loop for enterprise adoption
·
(
Main stage
 // presented in Japanese
)
·
Yuki Kitamura
Nomura Research Institute, Ltd.
Building with Claude on Google Cloud
·
(
Breakout stage
 // presented in Japanese
)
·
Ivan Nardini
Google Cloud
Kaz Sato
Google Cloud
16:30 – 17:15
Build a proactive agent workflow with Claude Code
·
(
Workshop
)
·
Ash Prabaker
Anthropic
Christian Ryan
Anthropic
16:50 – 17:20
Getting more out of the Claude Platform
·
(
Main stage
)
·
Brad Abrams
Anthropic
Rod Howarth
Anthropic
Toward human-on-the-loop: How Mercari is transforming our software development into AI-native
·
(
Breakout stage
 // presented in Japanese
)
·
Yu Nakai
Mercari, Inc.
17:30 – 18:15
The prompting playbook
·
(
Workshop
)
·
Hannah Moran
Anthropic
17:35 – 18:05
The democratization of software development, and the future of the Japanese community
·
(
Main stage
 // presented in Japanese
)
·
Junichiro Tsuji
Anthropic
18:00 – 20:00
Evening reception

Keynotes, demos, and conversations with the teams behind Claude. Recorded at Code w/ Claude 2026 Tokyo and ready to replay.