Stop babysitting your AI and start orchestrating it. A walkthrough of the workflows Claude Code engineers use to get the most out of the agent.

Demos and office hours run all day. Drop by for a demo between sessions. Sign up in advance for office hours. All times in Japan Standard Time (JST).

A note on language. Sessions run primarily in English with some in Japanese (marked on the agenda), and live simultaneous interpretation is available in both directions throughout the event. Office hours are held in English.

08:00 – 09:00
Check-in and breakfast
09:00 – 10:00
Opening keynote
·
(Main stage)
·
Angela Jiang
Anthropic
Cat Wu
Anthropic
Dianne Penn
Anthropic
Katelyn Lesse
Anthropic
10:00 – 10:30
Morning break
10:30 – 11:00
What's new in Claude Code
·
(
Main stage
)
·
Charmaine Lee
Anthropic
Memory and dreaming for self-learning agents
·
(
Breakout stage
)
·
Mahesh Murag
Anthropic
10:30 – 11:15
Picking the right model
·
(
Workshop
)
·
Rodrigo Olivares
Anthropic
11:15 – 11:45
The expanding toolkit
·
(
Breakout stage
)
·
Jake Dejno
Anthropic
11:30 – 12:15
Beyond the basics with Claude Code
·
(
Workshop
)
·
Sosuke Suzuki
Anthropic
12:00 – 12:30
How to get to production faster with Claude Managed Agents
·
(
Main stage
)
·
Jess Yan
Anthropic
Michael Cohen
Anthropic
Yusuke Kaji
Rakuten Group, Inc.
From "AI-assisted" to "AI-delegated": Redesigning the development process to standardize AI across the org
·
(
Breakout stage
 // presented in Japanese
)
·
Kohei Noguchi
CyberAgent, Inc. / MG-DX Inc.
12:30 – 14:00
Lunch
12:30 – 13:15
Stop babysitting your agents
·
(
Workshop
)
·
Sid Bidasaria
Anthropic
13:30 – 14:15
AI with Claude on AWS: From code to orchestration
·
(
Workshop
 // presented in Japanese
)
·
Kazuya Iwami
AWS
13:50 – 14:20
Rakuten's AI-nization: Autonomy × empowerment
·
(
Main stage
 // presented in Japanese
)
·
Yusuke Kaji
Rakuten Group, Inc.
The thinking lever
·
(
Breakout stage
)
·
Donny Greenberg
Anthropic
14:30 – 15:15
14:35 – 15:05
Building an AI-native engineering organization at Mizuho
·
(
Main stage
 // presented in Japanese
)
·
Kentaro Someya
Mizuho Financial Group, Inc.
Tatsuto Fujii
Mizuho Financial Group, Inc.
Running an AI-native engineering org
·
(
Breakout stage
)
·
Fiona Fung
Anthropic
15:20 – 15:50
The capability curve
·
(
Main stage
)
·
Theo Chu
Anthropic
Rebuilding SaaS for AI: Where the done-for-you experience finally began
·
(
Breakout stage
 // presented in Japanese
)
·
Ryu Yokoji
freee K.K.
15:30 – 16:15
Build AI agents using Claude in Microsoft Foundry
·
(
Workshop
 // presented in Japanese
)
·
Madoka Chiyoda
Microsoft
Nobu Tanahashi
Microsoft
16:05 – 16:35
How NRI picks models with business-task benchmarks: A continuous eval loop for enterprise adoption
·
(
Main stage
 // presented in Japanese
)
·
Yuki Kitamura
Nomura Research Institute, Ltd.
Building with Claude on Google Cloud
·
(
Breakout stage
 // presented in Japanese
)
·
Ivan Nardini
Google Cloud
Kaz Sato
Google Cloud
16:30 – 17:15
Build a proactive agent workflow with Claude Code
·
(
Workshop
)
·
Ash Prabaker
Anthropic
Christian Ryan
Anthropic
16:50 – 17:20
Getting more out of the Claude Platform
·
(
Main stage
)
·
Brad Abrams
Anthropic
Rod Howarth
Anthropic
Toward human-on-the-loop: How Mercari is transforming our software development into AI-native
·
(
Breakout stage
 // presented in Japanese
)
·
Yu Nakai
Mercari, Inc.
17:30 – 18:15
The prompting playbook
·
(
Workshop
)
·
Hannah Moran
Anthropic
17:35 – 18:05
The democratization of software development, and the future of the Japanese community
·
(
Main stage
 // presented in Japanese
)
·
Junichiro Tsuji
Anthropic
18:00 – 20:00
Evening reception

Keynotes, demos, and conversations with the teams behind Claude. Recorded at Code w/ Claude 2026 Tokyo and ready to replay.