Frontier models are getting more capable, fast. Where the curve is going, and what it means for developers building on Claude.

Demos and office hours run all day. Drop by for a demo between sessions. Sign up in advance for office hours. All times in Japan Standard Time (JST).

A note on language. Sessions run primarily in English with some in Japanese (marked on the agenda), and live simultaneous interpretation is available in both directions throughout the event. Office hours are held in English.

08:00 – 09:00
Check-in and breakfast
09:00 – 10:00
Opening keynote
·
(Main stage)
·
Angela Jiang
Anthropic
Cat Wu
Anthropic
Dianne Penn
Anthropic
Katelyn Lesse
Anthropic
10:00 – 10:30
Morning break
10:30 – 11:00
What's new in Claude Code
·
(
Main stage
)
·
Charmaine Lee
Anthropic
Memory and dreaming for self-learning agents
·
(
Breakout stage
)
·
Mahesh Murag
Anthropic
10:30 – 11:15
Picking the right model
·
(
Workshop
)
·
Rodrigo Olivares
Anthropic
11:15 – 11:45
The expanding toolkit
·
(
Breakout stage
)
·
Jake Dejno
Anthropic
11:30 – 12:15
Beyond the basics with Claude Code
·
(
Workshop
)
·
Sosuke Suzuki
Anthropic
12:00 – 12:30
How to get to production faster with Claude Managed Agents
·
(
Main stage
)
·
Jess Yan
Anthropic
Michael Cohen
Anthropic
Yusuke Kaji
Rakuten Group, Inc.
From "AI-assisted" to "AI-delegated": Redesigning the development process to standardize AI across the org
·
(
Breakout stage
 // presented in Japanese
)
·
Kohei Noguchi
CyberAgent, Inc. / MG-DX Inc.
12:30 – 14:00
Lunch
12:30 – 13:15
Stop babysitting your agents
·
(
Workshop
)
·
Sid Bidasaria
Anthropic
13:30 – 14:15
AI with Claude on AWS: From code to orchestration
·
(
Workshop
 // presented in Japanese
)
·
Kazuya Iwami
AWS
13:50 – 14:20
Rakuten's AI-nization: Autonomy × empowerment
·
(
Main stage
 // presented in Japanese
)
·
Yusuke Kaji
Rakuten Group, Inc.
The thinking lever
·
(
Breakout stage
)
·
Donny Greenberg
Anthropic
14:30 – 15:15
14:35 – 15:05
Building an AI-native engineering organization at Mizuho
·
(
Main stage
 // presented in Japanese
)
·
Kentaro Someya
Mizuho Financial Group, Inc.
Tatsuto Fujii
Mizuho Financial Group, Inc.
Running an AI-native engineering org
·
(
Breakout stage
)
·
Fiona Fung
Anthropic
15:20 – 15:50
The capability curve
·
(
Main stage
)
·
Theo Chu
Anthropic
Rebuilding SaaS for AI: Where the done-for-you experience finally began
·
(
Breakout stage
 // presented in Japanese
)
·
Ryu Yokoji
freee K.K.
15:30 – 16:15
Build AI agents using Claude in Microsoft Foundry
·
(
Workshop
 // presented in Japanese
)
·
Madoka Chiyoda
Microsoft
Nobu Tanahashi
Microsoft
16:05 – 16:35
How NRI picks models with business-task benchmarks: A continuous eval loop for enterprise adoption
·
(
Main stage
 // presented in Japanese
)
·
Yuki Kitamura
Nomura Research Institute, Ltd.
Building with Claude on Google Cloud
·
(
Breakout stage
 // presented in Japanese
)
·
Ivan Nardini
Google Cloud
Kaz Sato
Google Cloud
16:30 – 17:15
Build a proactive agent workflow with Claude Code
·
(
Workshop
)
·
Ash Prabaker
Anthropic
Christian Ryan
Anthropic
16:50 – 17:20
Getting more out of the Claude Platform
·
(
Main stage
)
·
Brad Abrams
Anthropic
Rod Howarth
Anthropic
Toward human-on-the-loop: How Mercari is transforming our software development into AI-native
·
(
Breakout stage
 // presented in Japanese
)
·
Yu Nakai
Mercari, Inc.
17:30 – 18:15
The prompting playbook
·
(
Workshop
)
·
Hannah Moran
Anthropic
17:35 – 18:05
The democratization of software development, and the future of the Japanese community
·
(
Main stage
 // presented in Japanese
)
·
Junichiro Tsuji
Anthropic
18:00 – 20:00
Evening reception

Keynotes, demos, and conversations with the teams behind Claude. Recorded at Code w/ Claude 2026 Tokyo and ready to replay.