Over the last year, capabilities that used to require heavy scaffolding have moved into the model: reliable tool use, context management, writing and running code, computer use, and more. This session walks through these capabilities, shows what changed between model generations, and demonstrates how they compose into agents that finish work instead of just starting it.

Demos and office hours run all day. Drop by for a demo between sessions. Sign up in advance for office hours. All times in Japan Standard Time (JST).

A note on language. Sessions run primarily in English with some in Japanese (marked on the agenda), and live simultaneous interpretation is available in both directions throughout the event. Office hours are held in English.

08:00 – 09:00
Check-in and breakfast
09:00 – 10:00
Opening keynote
·
(Main stage)
·
Angela Jiang
Anthropic
Cat Wu
Anthropic
Dianne Penn
Anthropic
Katelyn Lesse
Anthropic
10:00 – 10:30
Morning break
10:30 – 11:00
What's new in Claude Code
·
(
Main stage
)
·
Charmaine Lee
Anthropic
Memory and dreaming for self-learning agents
·
(
Breakout stage
)
·
Mahesh Murag
Anthropic
10:30 – 11:15
Picking the right model
·
(
Workshop
)
·
Rodrigo Olivares
Anthropic
11:15 – 11:45
The expanding toolkit
·
(
Breakout stage
)
·
Jake Dejno
Anthropic
11:30 – 12:15
Beyond the basics with Claude Code
·
(
Workshop
)
·
Sosuke Suzuki
Anthropic
12:00 – 12:30
How to get to production faster with Claude Managed Agents
·
(
Main stage
)
·
Jess Yan
Anthropic
Michael Cohen
Anthropic
Yusuke Kaji
Rakuten Group, Inc.
From "AI-assisted" to "AI-delegated": Redesigning the development process to standardize AI across the org
·
(
Breakout stage
 // presented in Japanese
)
·
Kohei Noguchi
CyberAgent, Inc. / MG-DX Inc.
12:30 – 14:00
Lunch
12:30 – 13:15
Stop babysitting your agents
·
(
Workshop
)
·
Sid Bidasaria
Anthropic
13:30 – 14:15
AI with Claude on AWS: From code to orchestration
·
(
Workshop
 // presented in Japanese
)
·
Kazuya Iwami
AWS
13:50 – 14:20
Rakuten's AI-nization: Autonomy × empowerment
·
(
Main stage
 // presented in Japanese
)
·
Yusuke Kaji
Rakuten Group, Inc.
The thinking lever
·
(
Breakout stage
)
·
Donny Greenberg
Anthropic
14:30 – 15:15
14:35 – 15:05
Building an AI-native engineering organization at Mizuho
·
(
Main stage
 // presented in Japanese
)
·
Kentaro Someya
Mizuho Financial Group, Inc.
Tatsuto Fujii
Mizuho Financial Group, Inc.
Running an AI-native engineering org
·
(
Breakout stage
)
·
Fiona Fung
Anthropic
15:20 – 15:50
The capability curve
·
(
Main stage
)
·
Theo Chu
Anthropic
Rebuilding SaaS for AI: Where the done-for-you experience finally began
·
(
Breakout stage
 // presented in Japanese
)
·
Ryu Yokoji
freee K.K.
15:30 – 16:15
Build AI agents using Claude in Microsoft Foundry
·
(
Workshop
 // presented in Japanese
)
·
Madoka Chiyoda
Microsoft
Nobu Tanahashi
Microsoft
16:05 – 16:35
How NRI picks models with business-task benchmarks: A continuous eval loop for enterprise adoption
·
(
Main stage
 // presented in Japanese
)
·
Yuki Kitamura
Nomura Research Institute, Ltd.
Building with Claude on Google Cloud
·
(
Breakout stage
 // presented in Japanese
)
·
Ivan Nardini
Google Cloud
Kaz Sato
Google Cloud
16:30 – 17:15
Build a proactive agent workflow with Claude Code
·
(
Workshop
)
·
Ash Prabaker
Anthropic
Christian Ryan
Anthropic
16:50 – 17:20
Getting more out of the Claude Platform
·
(
Main stage
)
·
Brad Abrams
Anthropic
Rod Howarth
Anthropic
Toward human-on-the-loop: How Mercari is transforming our software development into AI-native
·
(
Breakout stage
 // presented in Japanese
)
·
Yu Nakai
Mercari, Inc.
17:30 – 18:15
The prompting playbook
·
(
Workshop
)
·
Hannah Moran
Anthropic
17:35 – 18:05
The democratization of software development, and the future of the Japanese community
·
(
Main stage
 // presented in Japanese
)
·
Junichiro Tsuji
Anthropic
18:00 – 20:00
Evening reception

Keynotes, demos, and conversations with the teams behind Claude. Recorded at Code w/ Claude 2026 Tokyo and ready to replay.

The expanding toolkit | Session | Code w/ Claude 2026