How to apply core prompting principles to agentic systems that plan, act, and adapt.

Demos and office hours run all day. Drop by for a demo between sessions. Sign up in advance for office hours. All times in Japan Standard Time (JST).

A note on language. Sessions run primarily in English with some in Japanese (marked on the agenda), and live simultaneous interpretation is available in both directions throughout the event. Office hours are held in English.

08:00 – 09:00
Check-in and breakfast
09:00 – 10:00
Opening keynote
·
(Main stage)
·
Angela Jiang
Anthropic
Cat Wu
Anthropic
Dianne Penn
Anthropic
Katelyn Lesse
Anthropic
10:00 – 10:30
Morning break
10:30 – 11:00
What's new in Claude Code
·
(
Main stage
)
·
Charmaine Lee
Anthropic
Memory and dreaming for self-learning agents
·
(
Breakout stage
)
·
Mahesh Murag
Anthropic
10:30 – 11:15
Picking the right model
·
(
Workshop
)
·
Rodrigo Olivares
Anthropic
11:15 – 11:45
The expanding toolkit
·
(
Breakout stage
)
·
Jake Dejno
Anthropic
11:30 – 12:15
Beyond the basics with Claude Code
·
(
Workshop
)
·
Sosuke Suzuki
Anthropic
12:00 – 12:30
How to get to production faster with Claude Managed Agents
·
(
Main stage
)
·
Jess Yan
Anthropic
Michael Cohen
Anthropic
Yusuke Kaji
Rakuten Group, Inc.
From "AI-assisted" to "AI-delegated": Redesigning the development process to standardize AI across the org
·
(
Breakout stage
 // presented in Japanese
)
·
Kohei Noguchi
CyberAgent, Inc. / MG-DX Inc.
12:30 – 14:00
Lunch
12:30 – 13:15
Stop babysitting your agents
·
(
Workshop
)
·
Sid Bidasaria
Anthropic
13:30 – 14:15
AI with Claude on AWS: From code to orchestration
·
(
Workshop
 // presented in Japanese
)
·
Kazuya Iwami
AWS
13:50 – 14:20
Rakuten's AI-nization: Autonomy × empowerment
·
(
Main stage
 // presented in Japanese
)
·
Yusuke Kaji
Rakuten Group, Inc.
The thinking lever
·
(
Breakout stage
)
·
Donny Greenberg
Anthropic
14:30 – 15:15
14:35 – 15:05
Building an AI-native engineering organization at Mizuho
·
(
Main stage
 // presented in Japanese
)
·
Kentaro Someya
Mizuho Financial Group, Inc.
Tatsuto Fujii
Mizuho Financial Group, Inc.
Running an AI-native engineering org
·
(
Breakout stage
)
·
Fiona Fung
Anthropic
15:20 – 15:50
The capability curve
·
(
Main stage
)
·
Theo Chu
Anthropic
Rebuilding SaaS for AI: Where the done-for-you experience finally began
·
(
Breakout stage
 // presented in Japanese
)
·
Ryu Yokoji
freee K.K.
15:30 – 16:15
Build AI agents using Claude in Microsoft Foundry
·
(
Workshop
 // presented in Japanese
)
·
Madoka Chiyoda
Microsoft
Nobu Tanahashi
Microsoft
16:05 – 16:35
How NRI picks models with business-task benchmarks: A continuous eval loop for enterprise adoption
·
(
Main stage
 // presented in Japanese
)
·
Yuki Kitamura
Nomura Research Institute, Ltd.
Building with Claude on Google Cloud
·
(
Breakout stage
 // presented in Japanese
)
·
Ivan Nardini
Google Cloud
Kaz Sato
Google Cloud
16:30 – 17:15
Build a proactive agent workflow with Claude Code
·
(
Workshop
)
·
Ash Prabaker
Anthropic
Christian Ryan
Anthropic
16:50 – 17:20
Getting more out of the Claude Platform
·
(
Main stage
)
·
Brad Abrams
Anthropic
Rod Howarth
Anthropic
Toward human-on-the-loop: How Mercari is transforming our software development into AI-native
·
(
Breakout stage
 // presented in Japanese
)
·
Yu Nakai
Mercari, Inc.
17:30 – 18:15
The prompting playbook
·
(
Workshop
)
·
Hannah Moran
Anthropic
17:35 – 18:05
The democratization of software development, and the future of the Japanese community
·
(
Main stage
 // presented in Japanese
)
·
Junichiro Tsuji
Anthropic
18:00 – 20:00
Evening reception

Keynotes, demos, and conversations with the teams behind Claude. Recorded at Code w/ Claude 2026 Tokyo and ready to replay.

The prompting playbook | Session | Code w/ Claude 2026