Adaptive thinking and effort controls give developers a new decision: how much should Claude reason for a given task? This session covers thinking budgets, effort levels, and the cost, latency, and quality tradeoffs involved.

Demos and office hours run all day. Drop by for a demo between sessions. Sign up in advance for office hours. All times in Japan Standard Time (JST).

A note on language. Sessions run primarily in English with some in Japanese (marked on the agenda), and live simultaneous interpretation is available in both directions throughout the event. Office hours are held in English.

08:00 – 09:00
Check-in and breakfast
09:00 – 10:00
Opening keynote
·
(Main stage)
·
Angela Jiang
Anthropic
Cat Wu
Anthropic
Dianne Penn
Anthropic
Katelyn Lesse
Anthropic
10:00 – 10:30
Morning break
10:30 – 11:00
What's new in Claude Code
·
(
Main stage
)
·
Charmaine Lee
Anthropic
Memory and dreaming for self-learning agents
·
(
Breakout stage
)
·
Mahesh Murag
Anthropic
10:30 – 11:15
Picking the right model
·
(
Workshop
)
·
Rodrigo Olivares
Anthropic
11:15 – 11:45
The expanding toolkit
·
(
Breakout stage
)
·
Jake Dejno
Anthropic
11:30 – 12:15
Beyond the basics with Claude Code
·
(
Workshop
)
·
Sosuke Suzuki
Anthropic
12:00 – 12:30
How to get to production faster with Claude Managed Agents
·
(
Main stage
)
·
Jess Yan
Anthropic
Michael Cohen
Anthropic
Yusuke Kaji
Rakuten Group, Inc.
From "AI-assisted" to "AI-delegated": Redesigning the development process to standardize AI across the org
·
(
Breakout stage
 // presented in Japanese
)
·
Kohei Noguchi
CyberAgent, Inc. / MG-DX Inc.
12:30 – 14:00
Lunch
12:30 – 13:15
Stop babysitting your agents
·
(
Workshop
)
·
Sid Bidasaria
Anthropic
13:30 – 14:15
AI with Claude on AWS: From code to orchestration
·
(
Workshop
 // presented in Japanese
)
·
Kazuya Iwami
AWS
13:50 – 14:20
Rakuten's AI-nization: Autonomy × empowerment
·
(
Main stage
 // presented in Japanese
)
·
Yusuke Kaji
Rakuten Group, Inc.
The thinking lever
·
(
Breakout stage
)
·
Donny Greenberg
Anthropic
14:30 – 15:15
14:35 – 15:05
Building an AI-native engineering organization at Mizuho
·
(
Main stage
 // presented in Japanese
)
·
Kentaro Someya
Mizuho Financial Group, Inc.
Tatsuto Fujii
Mizuho Financial Group, Inc.
Running an AI-native engineering org
·
(
Breakout stage
)
·
Fiona Fung
Anthropic
15:20 – 15:50
The capability curve
·
(
Main stage
)
·
Theo Chu
Anthropic
Rebuilding SaaS for AI: Where the done-for-you experience finally began
·
(
Breakout stage
 // presented in Japanese
)
·
Ryu Yokoji
freee K.K.
15:30 – 16:15
Build AI agents using Claude in Microsoft Foundry
·
(
Workshop
 // presented in Japanese
)
·
Madoka Chiyoda
Microsoft
Nobu Tanahashi
Microsoft
16:05 – 16:35
How NRI picks models with business-task benchmarks: A continuous eval loop for enterprise adoption
·
(
Main stage
 // presented in Japanese
)
·
Yuki Kitamura
Nomura Research Institute, Ltd.
Building with Claude on Google Cloud
·
(
Breakout stage
 // presented in Japanese
)
·
Ivan Nardini
Google Cloud
Kaz Sato
Google Cloud
16:30 – 17:15
Build a proactive agent workflow with Claude Code
·
(
Workshop
)
·
Ash Prabaker
Anthropic
Christian Ryan
Anthropic
16:50 – 17:20
Getting more out of the Claude Platform
·
(
Main stage
)
·
Brad Abrams
Anthropic
Rod Howarth
Anthropic
Toward human-on-the-loop: How Mercari is transforming our software development into AI-native
·
(
Breakout stage
 // presented in Japanese
)
·
Yu Nakai
Mercari, Inc.
17:30 – 18:15
The prompting playbook
·
(
Workshop
)
·
Hannah Moran
Anthropic
17:35 – 18:05
The democratization of software development, and the future of the Japanese community
·
(
Main stage
 // presented in Japanese
)
·
Junichiro Tsuji
Anthropic
18:00 – 20:00
Evening reception

Keynotes, demos, and conversations with the teams behind Claude. Recorded at Code w/ Claude 2026 Tokyo and ready to replay.