A twenty-minute summary of what's new in Claude Code: what shipped, why we built it, and how to get started.

Demos and office hours run all day. Drop by for a demo between sessions. Sign up in advance for office hours. All times in Japan Standard Time (JST).

A note on language. Sessions run primarily in English with some in Japanese (marked on the agenda), and live simultaneous interpretation is available in both directions throughout the event. Office hours are held in English.

08:00 – 09:00
Check-in and breakfast
09:00 – 10:00
Opening keynote
·
(Main stage)
·
Angela Jiang
Anthropic
Cat Wu
Anthropic
Dianne Penn
Anthropic
Katelyn Lesse
Anthropic
10:00 – 10:30
Morning break
10:30 – 11:00
What's new in Claude Code
·
(
Main stage
)
·
Charmaine Lee
Anthropic
Memory and dreaming for self-learning agents
·
(
Breakout stage
)
·
Mahesh Murag
Anthropic
10:30 – 11:15
Picking the right model
·
(
Workshop
)
·
Rodrigo Olivares
Anthropic
11:15 – 11:45
The expanding toolkit
·
(
Breakout stage
)
·
Jake Dejno
Anthropic
11:30 – 12:15
Beyond the basics with Claude Code
·
(
Workshop
)
·
Sosuke Suzuki
Anthropic
12:00 – 12:30
How to get to production faster with Claude Managed Agents
·
(
Main stage
)
·
Jess Yan
Anthropic
Michael Cohen
Anthropic
Yusuke Kaji
Rakuten Group, Inc.
From "AI-assisted" to "AI-delegated": Redesigning the development process to standardize AI across the org
·
(
Breakout stage
 // presented in Japanese
)
·
Kohei Noguchi
CyberAgent, Inc. / MG-DX Inc.
12:30 – 14:00
Lunch
12:30 – 13:15
Stop babysitting your agents
·
(
Workshop
)
·
Sid Bidasaria
Anthropic
13:30 – 14:15
AI with Claude on AWS: From code to orchestration
·
(
Workshop
 // presented in Japanese
)
·
Kazuya Iwami
AWS
13:50 – 14:20
Rakuten's AI-nization: Autonomy × empowerment
·
(
Main stage
 // presented in Japanese
)
·
Yusuke Kaji
Rakuten Group, Inc.
The thinking lever
·
(
Breakout stage
)
·
Donny Greenberg
Anthropic
14:30 – 15:15
14:35 – 15:05
Building an AI-native engineering organization at Mizuho
·
(
Main stage
 // presented in Japanese
)
·
Kentaro Someya
Mizuho Financial Group, Inc.
Tatsuto Fujii
Mizuho Financial Group, Inc.
Running an AI-native engineering org
·
(
Breakout stage
)
·
Fiona Fung
Anthropic
15:20 – 15:50
The capability curve
·
(
Main stage
)
·
Theo Chu
Anthropic
Rebuilding SaaS for AI: Where the done-for-you experience finally began
·
(
Breakout stage
 // presented in Japanese
)
·
Ryu Yokoji
freee K.K.
15:30 – 16:15
Build AI agents using Claude in Microsoft Foundry
·
(
Workshop
 // presented in Japanese
)
·
Madoka Chiyoda
Microsoft
Nobu Tanahashi
Microsoft
16:05 – 16:35
How NRI picks models with business-task benchmarks: A continuous eval loop for enterprise adoption
·
(
Main stage
 // presented in Japanese
)
·
Yuki Kitamura
Nomura Research Institute, Ltd.
Building with Claude on Google Cloud
·
(
Breakout stage
 // presented in Japanese
)
·
Ivan Nardini
Google Cloud
Kaz Sato
Google Cloud
16:30 – 17:15
Build a proactive agent workflow with Claude Code
·
(
Workshop
)
·
Ash Prabaker
Anthropic
Christian Ryan
Anthropic
16:50 – 17:20
Getting more out of the Claude Platform
·
(
Main stage
)
·
Brad Abrams
Anthropic
Rod Howarth
Anthropic
Toward human-on-the-loop: How Mercari is transforming our software development into AI-native
·
(
Breakout stage
 // presented in Japanese
)
·
Yu Nakai
Mercari, Inc.
17:30 – 18:15
The prompting playbook
·
(
Workshop
)
·
Hannah Moran
Anthropic
17:35 – 18:05
The democratization of software development, and the future of the Japanese community
·
(
Main stage
 // presented in Japanese
)
·
Junichiro Tsuji
Anthropic
18:00 – 20:00
Evening reception

Keynotes, demos, and conversations with the teams behind Claude. Recorded at Code w/ Claude 2026 Tokyo and ready to replay.

What's new in Claude Code | Session | Code w/ Claude 2026